---
title: Use WIF with AWS
url: https://platform.claude.com/docs/en/manage-claude/wif-providers/aws
description: Authenticate AWS workloads on Lambda, EC2, ECS, or EKS to the Claude API with Workload Identity Federation and STS-issued identity tokens.
---

AWS workloads authenticate to the Claude API by exchanging an AWS-signed OIDC identity token. The recommended path calls the AWS STS [`GetWebIdentityToken`](https://docs.aws.amazon.com/STS/latest/APIReference/API_GetWebIdentityToken.html) API, which works anywhere the workload has AWS credentials: Lambda, EC2, ECS, and EKS. EKS workloads can alternatively use the [Kubernetes projected-token path](https://platform.claude.com/docs/en/manage-claude/wif-providers/aws#use-eks-projected-service-account-tokens). It has fewer configuration steps but works only inside a pod.

This guide shows both paths. For the underlying concepts (service accounts, federation issuers, and federation rules), see [Workload Identity Federation](https://platform.claude.com/docs/en/manage-claude/workload-identity-federation).

## Prerequisites

* Familiarity with [Workload Identity Federation (WIF) concepts](https://platform.claude.com/docs/en/manage-claude/workload-identity-federation#concepts): service accounts, federation issuers, and federation rules.
* An AWS workload (EKS pod, ECS task, Lambda function, or EC2 instance) with an attached IAM role.
* The `aws` CLI or an AWS SDK available in the workload.
* Permission to create service accounts, federation issuers, and federation rules in the Claude Console for your Anthropic organization.

## Use STS web identity tokens (recommended)

The AWS STS `GetWebIdentityToken` API returns an OIDC token signed by AWS that asserts the caller’s IAM identity. Because it uses the workload’s ambient AWS credentials, the same integration covers Lambda, EC2, ECS, and EKS.

### Configure AWS

<Steps>
  <Step title="Enable outbound web identity federation for the account">
    This is an account-level flag, off by default. In the AWS console, open **IAM**, select **Account settings**, and enable **Outbound web identity federation**. To enable it programmatically:

    ```bash
    python3 -c "import boto3; boto3.client('iam').enable_outbound_web_identity_federation()"
    ```

    If this is not enabled, calls to `GetWebIdentityToken` fail with `OutboundWebIdentityFederationDisabledException`.
  </Step>

  <Step title="Grant the workload’s IAM role permission to call the API">
    Attach this policy to the IAM role that your Lambda function, EC2 instance, or ECS task runs as:

    ```json
    {
      "Version": "2012-10-17",
      "Statement": [
        {
          "Effect": "Allow",
          "Action": ["sts:GetWebIdentityToken"],
          "Resource": "*"
        }
      ]
    }
    ```
  </Step>

  <Step title="Find your account’s STS issuer URL">
    After you enable outbound federation, the **IAM > Account settings** page shows a **Get Token Issuer URL** field with a value of the form `https://<uuid>.tokens.sts.global.api.aws`. This URL is unique to your AWS account. Copy it for the next step. To retrieve it programmatically:

    ```bash
    python3 -c "import boto3; print(boto3.client('iam').get_outbound_web_identity_federation_info())"
    ```
  </Step>
</Steps>

### Configure Anthropic

In the Claude Console, go to the [Workload identity](https://platform.claude.com/keys/workload-identity) page (`platform.claude.com/keys/workload-identity`), click **Connect workload**, and select the **AWS** tile. The wizard walks you through registering the issuer, creating a service account, and creating a federation rule.

The wizard creates these resources for you. Use the following values whether you enter them in the wizard or send them to the [Admin API](https://platform.claude.com/docs/en/manage-claude/wif-admin-api):

**Federation issuer:** Register your account’s STS issuer URL, which you copied in the previous step. It exposes a public JWKS endpoint, so use discovery mode.

```json
{
  "name": "aws-sts",
  "issuer_url": "https://<uuid>.tokens.sts.global.api.aws",
  "jwks": { "type": "discovery" }
}
```

**Federation rule:** Match the audience you pass to `GetWebIdentityToken` and the calling role’s ARN in the `sub` claim, in the form `arn:aws:iam::<account>:role/<role-name>`. The token also carries an `https://sts.amazonaws.com/` claim with `aws_account`, `org_id`, `principal_id`, and any `request_tags` you passed. For finer control, match on those with a Common Expression Language (CEL) `condition`.

```json
{
  "name": "prod-inference",
  "issuer_id": "fdis_...",
  "match": {
    "subject_prefix": "arn:aws:iam::123456789012:role/inference-worker",
    "audience": "https://api.anthropic.com"
  },
  "target": { "type": "service_account", "service_account_id": "svac_..." },
  "workspace_id": "wrkspc_...",
  "oauth_scope": "workspace:developer",
  "token_lifetime_seconds": 600
}
```

Be as specific as the workload allows. Match the exact role ARN. Broaden `subject_prefix` (for example, to `arn:aws:iam::123456789012:role/*`) only if multiple IAM roles should map to the same Anthropic service account.

### Acquire and use the token

Call `GetWebIdentityToken` with `https://api.anthropic.com` as the audience, then pass the result to the SDK’s federation credentials through `identity_token_provider` (typescript: `identityTokenProvider`; php: `identityProvider`; csharp: `IdentityTokenProvider`; go: `option.WithFederationTokenProvider()`; java: `IdentityTokenConfig`; rust: `.identity_token()`). Where that option takes a token provider, the SDK calls STS again on each refresh.

<Note>
  `GetWebIdentityToken` is available only on regional STS endpoints. If your STS client reports that the operation does not exist, pin the client to a region (for example, `us-east-1`). Also make sure that your version of the AWS SDK includes the API.
</Note>

<CodeGroup>
  ```bash cURL
  JWT=$(aws sts get-web-identity-token \
    --region us-east-1 \
    --audience "https://api.anthropic.com" \
    --signing-algorithm RS256 \
    --duration-seconds 300 \
    --query WebIdentityToken --output text)

  ACCESS_TOKEN=$(curl -sS https://api.anthropic.com/v1/oauth/token \
    -H "content-type: application/json" \
    -d @- <<JSON | jq -r .access_token
  {
    "grant_type": "urn:ietf:params:oauth:grant-type:jwt-bearer",
    "assertion": "$JWT",
    "federation_rule_id": "$ANTHROPIC_FEDERATION_RULE_ID",
    "organization_id": "$ANTHROPIC_ORGANIZATION_ID",
    "service_account_id": "$ANTHROPIC_SERVICE_ACCOUNT_ID",
    "workspace_id": "$ANTHROPIC_WORKSPACE_ID"
  }
  JSON
  )

  curl https://api.anthropic.com/v1/messages \
    -H "authorization: Bearer $ACCESS_TOKEN" \
    -H "anthropic-version: 2026-10-21" \
    -H "content-type: application/json" \
    -d '{
      "model": "claude-opus-5-6",
      "max_tokens": 1024,
      "messages": [{"role": "user", "content": "Hello from AWS"}]
    }'
  ```

  ```bash CLI
  export ANTHROPIC_IDENTITY_TOKEN_FILE=$(mktemp)
  aws sts get-web-identity-token \
    --region us-east-1 \
    --audience "https://api.anthropic.com" \
    --signing-algorithm RS256 \
    --duration-seconds 300 \
    --query WebIdentityToken --output text > "$ANTHROPIC_IDENTITY_TOKEN_FILE"

  # ANTHROPIC_FEDERATION_RULE_ID, ANTHROPIC_ORGANIZATION_ID, and
  # ANTHROPIC_SERVICE_ACCOUNT_ID are read from the environment.
  # For a rule enabled for all workspaces or more than one, set ANTHROPIC_PROFILE
  # to a federation profile that sets workspace_id.
  ant messages create \
    --model claude-opus-5-6 \
    --max-tokens 1024 \
    --message '{role: user, content: "Hello from AWS"}'
  ```

  ```python Python
  import os

  import anthropic
  import boto3
  from anthropic import WorkloadIdentityCredentials


  def get_sts_web_identity_token() -> str:
      sts = boto3.client("sts", region_name="us-east-1")
      resp = sts.get_web_identity_token(
          Audience=["https://api.anthropic.com"],
          SigningAlgorithm="RS256",
          DurationSeconds=300,
      )
      return resp["WebIdentityToken"]


  client = anthropic.Anthropic(
      credentials=WorkloadIdentityCredentials(
          identity_token_provider=get_sts_web_identity_token,
          federation_rule_id=os.environ["ANTHROPIC_FEDERATION_RULE_ID"],
          organization_id=os.environ["ANTHROPIC_ORGANIZATION_ID"],
          service_account_id=os.environ["ANTHROPIC_SERVICE_ACCOUNT_ID"],
          workspace_id=os.environ.get("ANTHROPIC_WORKSPACE_ID"),
      ),
  )

  message = client.messages.create(
      model="claude-opus-5-6",
      max_tokens=1024,
      messages=[{"role": "user", "content": "Hello from AWS"}],
  )
  print(next(block.text for block in message.content if block.type == "text"))
  ```

  ```typescript TypeScript
  import Anthropic from "@anthropic-ai/sdk";
  import { oidcFederationProvider } from "@anthropic-ai/sdk/lib/credentials/oidc-federation";
  import { STSClient, GetWebIdentityTokenCommand } from "@aws-sdk/client-sts";

  const sts = new STSClient({ region: "us-east-1" });

  async function getStsWebIdentityToken(): Promise<string> {
    const out = await sts.send(
      new GetWebIdentityTokenCommand({
        Audience: ["https://api.anthropic.com"],
        SigningAlgorithm: "RS256",
        DurationSeconds: 300
      })
    );
    return out.WebIdentityToken!;
  }

  const client = new Anthropic({
    credentials: oidcFederationProvider({
      identityTokenProvider: getStsWebIdentityToken,
      federationRuleId: process.env.ANTHROPIC_FEDERATION_RULE_ID!,
      organizationId: process.env.ANTHROPIC_ORGANIZATION_ID!,
      serviceAccountId: process.env.ANTHROPIC_SERVICE_ACCOUNT_ID,
      workspaceId: process.env.ANTHROPIC_WORKSPACE_ID,
      baseURL: "https://api.anthropic.com",
      fetch
    })
  });

  const message = await client.messages.create({
    model: "claude-opus-5-6",
    max_tokens: 1024,
    messages: [{ role: "user", content: "Hello from AWS" }]
  });
  for (const block of message.content) {
    if (block.type === "text") {
      console.log(block.text);
    }
  }
  ```

  ```csharp C#
  using Amazon.SecurityToken;
  using Amazon.SecurityToken.Model;
  // ...
  using Anthropic.Credentials;
  // ...

  var credentials = new WorkloadIdentityCredentials(new WorkloadIdentityOptions
  {
      FederationRuleId = Environment.GetEnvironmentVariable("ANTHROPIC_FEDERATION_RULE_ID")!,
      OrganizationId = Environment.GetEnvironmentVariable("ANTHROPIC_ORGANIZATION_ID"),
      ServiceAccountId = Environment.GetEnvironmentVariable("ANTHROPIC_SERVICE_ACCOUNT_ID"),
      WorkspaceId = Environment.GetEnvironmentVariable("ANTHROPIC_WORKSPACE_ID"),
      IdentityTokenProvider = new StsTokenProvider(),
  });
  using var client = new AnthropicClient(new ClientOptions { Credentials = credentials });

  var message = await client.Messages.Create(new()
  {
      Model = Model.ClaudeOpus5_6,
      MaxTokens = 1024,
      Messages = [new UserMessageParam { Content = "Hello from AWS" }],
  });
  foreach (var block in message.Content)
  {
      if (block.Value is TextBlock textBlock)
      {
          Console.WriteLine(textBlock.Text);
      }
  }

  class StsTokenProvider : IIdentityTokenProvider
  {
      private readonly AmazonSecurityTokenServiceClient _sts = new(Amazon.RegionEndpoint.USEast1);

      public async Task<string> GetIdentityTokenAsync(CancellationToken ct = default)
      {
          var resp = await _sts.GetWebIdentityTokenAsync(new GetWebIdentityTokenRequest
          {
              Audience = ["https://api.anthropic.com"],
              SigningAlgorithm = "RS256",
              DurationSeconds = 300,
          }, ct);
          return resp.WebIdentityToken;
      }
  }
  ```

  ```go Go
  ctx := context.TODO()
  cfg, err := config.LoadDefaultConfig(ctx, config.WithRegion("us-east-1"))
  if err != nil {
  	panic(err)
  }
  stsClient := sts.NewFromConfig(cfg)

  getStsToken := option.IdentityTokenFunc(func(ctx context.Context) (string, error) {
  	out, err := stsClient.GetWebIdentityToken(ctx, &sts.GetWebIdentityTokenInput{
  		Audience:         []string{"https://api.anthropic.com"},
  		SigningAlgorithm: aws.String("RS256"),
  		DurationSeconds:  aws.Int32(300),
  	})
  	if err != nil {
  		return "", err
  	}
  	return *out.WebIdentityToken, nil
  })

  client := anthropic.NewClient(
  	option.WithFederationTokenProvider(getStsToken, option.FederationOptions{
  		FederationRuleID: os.Getenv("ANTHROPIC_FEDERATION_RULE_ID"),
  		OrganizationID:   os.Getenv("ANTHROPIC_ORGANIZATION_ID"),
  		ServiceAccountID: os.Getenv("ANTHROPIC_SERVICE_ACCOUNT_ID"),
  		WorkspaceID:      os.Getenv("ANTHROPIC_WORKSPACE_ID"),
  	}),
  )

  message, err := client.Messages.New(ctx, anthropic.MessageNewParams{
  	Model:     anthropic.ModelClaudeOpus5_6,
  	MaxTokens: 1024,
  	Messages: []anthropic.MessageParam{
  		anthropic.NewUserMessage(anthropic.NewTextBlock("Hello from AWS")),
  	},
  })
  if err != nil {
  	panic(err)
  }
  for _, block := range message.Content {
  	if textBlock, ok := block.AsAny().(anthropic.TextBlock); ok {
  		fmt.Println(textBlock.Text)
  		break
  	}
  }
  ```

  ```java Java
  import com.anthropic.config.AuthenticationConfig;
  import com.anthropic.config.AuthenticationType;
  import com.anthropic.config.IdentityTokenConfig;
  import com.anthropic.config.InMemoryProfileConfigProvider;
  import com.anthropic.config.ProfileConfig;
  // ...
  import software.amazon.awssdk.regions.Region;
  import software.amazon.awssdk.services.sts.StsClient;
  import software.amazon.awssdk.services.sts.model.GetWebIdentityTokenRequest;

  void main() {
      StsClient sts = StsClient.builder()
          .region(Region.US_EAST_1)
          .build();

      // The Java SDK takes the token itself or a file path, not a function; with
      // source("value"), path(...) holds the token. The SDK sends that same token
      // at every refresh of the Anthropic access token, which fails once it has
      // expired or, if it has a jti claim, been used. For a longer-running
      // process, pass source("file") and write a new token to the file before
      // each refresh.
      String stsToken = sts.getWebIdentityToken(
              GetWebIdentityTokenRequest.builder()
                  .audience("https://api.anthropic.com")
                  .signingAlgorithm("RS256")
                  .durationSeconds(300)
                  .build())
          .webIdentityToken();

      AnthropicClient client = AnthropicOkHttpClient.builder()
          .configurationProvider(InMemoryProfileConfigProvider.of(ProfileConfig.builder()
              .organizationId(System.getenv("ANTHROPIC_ORGANIZATION_ID"))
              .workspaceId(System.getenv("ANTHROPIC_WORKSPACE_ID"))
              .authentication(AuthenticationConfig.builder()
                  .type(AuthenticationType.OIDC_FEDERATION)
                  .federationRuleId(System.getenv("ANTHROPIC_FEDERATION_RULE_ID"))
                  .serviceAccountId(System.getenv("ANTHROPIC_SERVICE_ACCOUNT_ID"))
                  .identityToken(IdentityTokenConfig.builder()
                      .source("value")
                      .path(stsToken)
                      .build())
                  .build())
              .build()))
          .build();

      var message = client.messages().create(MessageCreateParams.builder()
          .model(Model.CLAUDE_OPUS_5_6)
          .maxTokens(1024)
          .addUserMessage("Hello from AWS")
          .build());

      IO.println(message.content());
  }
  ```

  ```php PHP
  use Anthropic\Client;
  use Anthropic\Lib\Credentials\CredentialResult;
  use Anthropic\Lib\Credentials\IdentityTokenProvider;
  use Anthropic\Lib\Credentials\TokenCache;
  use Anthropic\Lib\Credentials\WorkloadIdentityCredentials;
  use Aws\Sts\StsClient;

  $sts = new StsClient(['region' => 'us-east-1', 'version' => 'latest']);

  class StsIdentityToken implements IdentityTokenProvider
  {
      public function __construct(private StsClient $sts) {}

      public function getIdentityToken(): string
      {
          return $this->sts->getWebIdentityToken([
              'Audience' => ['https://api.anthropic.com'],
              'SigningAlgorithm' => 'RS256',
              'DurationSeconds' => 300,
          ])['WebIdentityToken'];
      }
  }

  $client = new Client(credentials: new CredentialResult(
      provider: new TokenCache(new WorkloadIdentityCredentials(
          identityProvider: new StsIdentityToken($sts),
          federationRuleId: getenv('ANTHROPIC_FEDERATION_RULE_ID'),
          organizationId: getenv('ANTHROPIC_ORGANIZATION_ID'),
          serviceAccountId: getenv('ANTHROPIC_SERVICE_ACCOUNT_ID'),
          workspaceId: getenv('ANTHROPIC_WORKSPACE_ID') ?: null,
      )),
  ));

  $message = $client->messages->create(
      model: 'claude-opus-5-6',
      maxTokens: 1024,
      messages: [['role' => 'user', 'content' => 'Hello from AWS']],
  );
  $textBlock = array_find($message->content, static fn ($block): bool => $block->type === 'text');
  echo $textBlock->text, PHP_EOL;
  ```

  ```ruby Ruby
  require "anthropic"
  require "aws-sdk-sts"

  sts = Aws::STS::Client.new(region: "us-east-1")
  client = Anthropic::Client.new(
    credentials: Anthropic::Credentials::WorkloadIdentity.new(
      identity_token_provider: -> {
        sts.get_web_identity_token(
          audience: ["https://api.anthropic.com"],
          signing_algorithm: "RS256",
          duration_seconds: 300,
        ).web_identity_token
      },
      federation_rule_id: ENV.fetch("ANTHROPIC_FEDERATION_RULE_ID"),
      organization_id: ENV.fetch("ANTHROPIC_ORGANIZATION_ID"),
      service_account_id: ENV.fetch("ANTHROPIC_SERVICE_ACCOUNT_ID"),
      workspace_id: ENV["ANTHROPIC_WORKSPACE_ID"],
    ),
  )

  message = client.messages.create(
    model: "claude-opus-5-6",
    max_tokens: 1024,
    messages: [{role: "user", content: "Hello from AWS"}]
  )
  puts message.content.find { it.type == :text }.text
  ```

  ```rust Rust
  use std::env;

  use anthropic::{
      ClientBuilder,
      credentials::{IdentityToken, WorkloadIdentity},
      types::messages::{MessageCreateParams, MessageParam, Model},
  };
  use anyhow::Context;
  use aws_config::BehaviorVersion;

  async fn get_sts_web_identity_token() -> anyhow::Result<String> {
      let config = aws_config::defaults(BehaviorVersion::latest())
          .region("us-east-1")
          .load()
          .await;
      let response = aws_sdk_sts::Client::new(&config)
          .get_web_identity_token()
          .audience("https://api.anthropic.com")
          .signing_algorithm("RS256")
          .duration_seconds(300)
          .send()
          .await?;
      response.web_identity_token.context("STS returned no token")
  }

  #[tokio::main]
  async fn main() -> anyhow::Result<()> {
      let workload = WorkloadIdentity::builder()
          .identity_token(IdentityToken::from_fn(get_sts_web_identity_token))
          .federation_rule_id(env::var("ANTHROPIC_FEDERATION_RULE_ID")?)
          .organization_id(env::var("ANTHROPIC_ORGANIZATION_ID")?)
          .service_account_id(env::var("ANTHROPIC_SERVICE_ACCOUNT_ID")?)
          .workspace_id(env::var("ANTHROPIC_WORKSPACE_ID").unwrap_or_default())
          .build();
      let client = ClientBuilder::from_env().credentials(workload).build()?;

      let question = MessageParam::user("Hello from AWS");
      let params = MessageCreateParams::builder()
          .model(Model::ClaudeOpus5_6)
          .max_tokens(1024)
          .messages([question])
          .build();
      let message = client.messages().create(params).await?;
      println!("{}", message.text());
      Ok(())
  }
  ```
</CodeGroup>

### Verify the setup

From inside the workload, exchange an STS-issued token directly and inspect the response:

```bash cURL
JWT=$(aws sts get-web-identity-token \
  --region us-east-1 \
  --audience "https://api.anthropic.com" \
  --signing-algorithm RS256 \
  --duration-seconds 300 \
  --query WebIdentityToken --output text)

curl -sS https://api.anthropic.com/v1/oauth/token \
  -H "content-type: application/json" \
  -d @- <<JSON
{
  "grant_type": "urn:ietf:params:oauth:grant-type:jwt-bearer",
  "assertion": "$JWT",
  "federation_rule_id": "fdrl_...",
  "organization_id": "00000000-0000-0000-0000-000000000000",
  "service_account_id": "svac_...",
  "workspace_id": "wrkspc_..."
}
JSON
```

A successful exchange returns an `access_token` starting with `sk-ant-oat01-` and an `expires_in` value in seconds. If the exchange fails with the opaque `401` `authentication_error` response (message `Authentication failed`), check the [authentication history page](https://platform.claude.com/keys/workload-identity?tab=history) in the Claude Console for the deny reason. Then see [Troubleshoot a failed exchange](https://platform.claude.com/docs/en/manage-claude/wif-reference#troubleshoot-a-failed-exchange). The most common AWS-side cause is an `iss` mismatch. Your account’s STS issuer URL must match the registered `issuer_url` exactly.

## Use EKS projected service-account tokens

If your workload runs in an EKS pod, you can skip the STS call and read a Kubernetes-projected service-account token directly from disk. Kubernetes natively projects an OIDC-compatible token into the pod, and the SDK can read it from a file path. This path has two fewer AWS configuration steps than the STS path but only works inside a pod. The underlying mechanism is the same as in [Use WIF with Kubernetes](https://platform.claude.com/docs/en/manage-claude/wif-providers/kubernetes).

This path also requires an EKS cluster with an [IAM OIDC provider enabled](https://docs.aws.amazon.com/eks/latest/userguide/enable-iam-roles-for-service-accounts.html) and `kubectl` access to the cluster.

### Configure your EKS cluster

<Steps>
  <Step title="Find your cluster’s OIDC issuer URL">
    Each EKS cluster has a unique OIDC issuer. Retrieve it with the AWS CLI:

    ```bash
    aws eks describe-cluster \
      --name <cluster-name> \
      --query "cluster.identity.oidc.issuer" \
      --output text
    ```

    The output looks like `https://oidc.eks.us-west-2.amazonaws.com/id/6FA42E7BFDE8549CB...`. You’ll register this URL as a federation issuer in the next section.
  </Step>

  <Step title="Create the service account and project an Anthropic-audience token">
    The EKS pod identity webhook detects the `eks.amazonaws.com/role-arn` annotation and automatically projects a token with `aud: sts.amazonaws.com`, exposing its path as `AWS_WEB_IDENTITY_TOKEN_FILE`. That token is for AWS role assumption. For the Anthropic exchange, project a second token with `audience: https://api.anthropic.com` and mount it at a dedicated path.

    ```yaml
    apiVersion: v1
    kind: ServiceAccount
    metadata:
      name: inference-worker
      namespace: inference
      annotations:
        eks.amazonaws.com/role-arn: arn:aws:iam::123456789012:role/inference-worker
    ```

    ```yaml
    apiVersion: v1
    kind: Pod
    metadata:
      name: inference-worker
      namespace: inference
    spec:
      serviceAccountName: inference-worker
      volumes:
        - name: anthropic-token
          projected:
            sources:
              - serviceAccountToken:
                  audience: https://api.anthropic.com
                  expirationSeconds: 600
                  path: token
      containers:
        - name: app
          image: your-registry/inference-worker:latest
          env:
            - name: ANTHROPIC_IDENTITY_TOKEN_FILE
              value: /var/run/secrets/anthropic.com/token
            - name: ANTHROPIC_FEDERATION_RULE_ID
              value: fdrl_...
            - name: ANTHROPIC_ORGANIZATION_ID
              value: 00000000-0000-0000-0000-000000000000
            - name: ANTHROPIC_SERVICE_ACCOUNT_ID
              value: svac_...
            - name: ANTHROPIC_WORKSPACE_ID  # required when the rule covers multiple workspaces
              value: wrkspc_...
          volumeMounts:
            - name: anthropic-token
              mountPath: /var/run/secrets/anthropic.com
              readOnly: true
    ```
  </Step>

  <Step title="Note the token’s claim shape">
    The projected token is a JSON Web Token (JWT) signed by your cluster’s OIDC issuer. Its `sub` claim follows the Kubernetes convention `system:serviceaccount:<namespace>:<service-account-name>`:

    ```json
    {
      "iss": "https://oidc.eks.us-west-2.amazonaws.com/id/6FA42E7BFDE8549CB...",
      "sub": "system:serviceaccount:inference:inference-worker",
      "aud": ["https://api.anthropic.com"],
      "kubernetes.io": {
        "namespace": "inference",
        "serviceaccount": { "name": "inference-worker", "uid": "..." }
      },
      "exp": 1775524120,
      "iat": 1775523520,
      "jti": "..."
    }
    ```

    The `serviceAccountToken` projection sets `aud` to `https://api.anthropic.com`. The separate token that IAM roles for service accounts (IRSA) injects at `AWS_WEB_IDENTITY_TOKEN_FILE` carries `aud: sts.amazonaws.com` and is for AWS API calls, not this exchange.
  </Step>
</Steps>

### Configure Anthropic

In the Claude Console, go to the [Workload identity](https://platform.claude.com/keys/workload-identity) page (`platform.claude.com/keys/workload-identity`), click **Connect workload**, and select the **AWS** tile. The wizard walks you through registering the issuer, creating a service account, and creating a federation rule.

The wizard creates these resources for you. Use the following values whether you enter them in the wizard or send them to the [Admin API](https://platform.claude.com/docs/en/manage-claude/wif-admin-api):

**Federation issuer:** EKS issuers expose a public JWKS endpoint, so use discovery mode. The issuer URL must exactly match the token’s `iss` claim. Register one issuer for each cluster.

```json
{
  "name": "prod-eks-uswest2",
  "issuer_url": "https://oidc.eks.us-west-2.amazonaws.com/id/6FA42E7BFDE8549CB...",
  "jwks": { "type": "discovery" }
}
```

**Federation rule:** Match the Kubernetes `sub` claim and the Anthropic audience `https://api.anthropic.com`. Project a dedicated service-account token with that audience. Don’t reuse the IRSA default `sts.amazonaws.com` token.

```json
{
  "name": "prod-inference",
  "issuer_id": "fdis_...",
  "match": {
    "subject_prefix": "system:serviceaccount:inference:inference-worker",
    "audience": "https://api.anthropic.com"
  },
  "target": { "type": "service_account", "service_account_id": "svac_..." },
  "workspace_id": "wrkspc_...",
  "oauth_scope": "workspace:developer",
  "token_lifetime_seconds": 3600
}
```

Be as specific as the workload allows. Loosen `subject_prefix` to `system:serviceaccount:inference:*` only if every service account in the namespace should map to the same Anthropic service account. The trailing `*` makes it a prefix match.

### Acquire and use the token

Inside the pod, the projected token is at `/var/run/secrets/anthropic.com/token` (exposed as `ANTHROPIC_IDENTITY_TOKEN_FILE` in the Pod spec). The SDK gets its identity token from that file and handles the exchange and refresh.

<CodeGroup>
  ```bash cURL
  JWT=$(cat "$ANTHROPIC_IDENTITY_TOKEN_FILE")

  ACCESS_TOKEN=$(curl -sS https://api.anthropic.com/v1/oauth/token \
    -H "content-type: application/json" \
    -d @- <<JSON | jq -r .access_token
  {
    "grant_type": "urn:ietf:params:oauth:grant-type:jwt-bearer",
    "assertion": "$JWT",
    "federation_rule_id": "$ANTHROPIC_FEDERATION_RULE_ID",
    "organization_id": "$ANTHROPIC_ORGANIZATION_ID",
    "service_account_id": "$ANTHROPIC_SERVICE_ACCOUNT_ID",
    "workspace_id": "$ANTHROPIC_WORKSPACE_ID"
  }
  JSON
  )

  curl https://api.anthropic.com/v1/messages \
    -H "authorization: Bearer $ACCESS_TOKEN" \
    -H "anthropic-version: 2026-10-21" \
    -H "content-type: application/json" \
    -d '{
      "model": "claude-opus-5-6",
      "max_tokens": 1024,
      "messages": [{"role": "user", "content": "Hello from EKS"}]
    }'
  ```

  ```bash CLI
  # Reads ANTHROPIC_FEDERATION_RULE_ID, ANTHROPIC_ORGANIZATION_ID,
  # ANTHROPIC_SERVICE_ACCOUNT_ID, and ANTHROPIC_IDENTITY_TOKEN_FILE.
  # For a rule enabled for all workspaces or more than one, set ANTHROPIC_PROFILE
  # to a federation profile that sets workspace_id.
  ant messages create \
    --model claude-opus-5-6 \
    --max-tokens 1024 \
    --message '{role: user, content: "Hello from EKS"}'
  ```

  ```python Python
  import os

  import anthropic
  from anthropic import IdentityTokenFile, WorkloadIdentityCredentials

  client = anthropic.Anthropic(
      credentials=WorkloadIdentityCredentials(
          identity_token_provider=IdentityTokenFile(
              os.environ["ANTHROPIC_IDENTITY_TOKEN_FILE"]
          ),
          federation_rule_id=os.environ["ANTHROPIC_FEDERATION_RULE_ID"],
          organization_id=os.environ["ANTHROPIC_ORGANIZATION_ID"],
          service_account_id=os.environ["ANTHROPIC_SERVICE_ACCOUNT_ID"],
          workspace_id=os.environ.get("ANTHROPIC_WORKSPACE_ID"),
      ),
  )

  message = client.messages.create(
      model="claude-opus-5-6",
      max_tokens=1024,
      messages=[{"role": "user", "content": "Hello from EKS"}],
  )
  print(next(block.text for block in message.content if block.type == "text"))
  ```

  ```typescript TypeScript
  import Anthropic from "@anthropic-ai/sdk";
  import { oidcFederationProvider } from "@anthropic-ai/sdk/lib/credentials/oidc-federation";
  import { identityTokenFromFile } from "@anthropic-ai/sdk/lib/credentials/identity-token";

  const client = new Anthropic({
    credentials: oidcFederationProvider({
      identityTokenProvider: identityTokenFromFile(process.env.ANTHROPIC_IDENTITY_TOKEN_FILE!),
      federationRuleId: process.env.ANTHROPIC_FEDERATION_RULE_ID!,
      organizationId: process.env.ANTHROPIC_ORGANIZATION_ID!,
      serviceAccountId: process.env.ANTHROPIC_SERVICE_ACCOUNT_ID,
      workspaceId: process.env.ANTHROPIC_WORKSPACE_ID,
      baseURL: "https://api.anthropic.com",
      fetch
    })
  });

  const message = await client.messages.create({
    model: "claude-opus-5-6",
    max_tokens: 1024,
    messages: [{ role: "user", content: "Hello from EKS" }]
  });
  for (const block of message.content) {
    if (block.type === "text") {
      console.log(block.text);
    }
  }
  ```

  ```csharp C#
  // Reads ANTHROPIC_FEDERATION_RULE_ID, ANTHROPIC_ORGANIZATION_ID,
  // ANTHROPIC_SERVICE_ACCOUNT_ID, ANTHROPIC_WORKSPACE_ID, and ANTHROPIC_IDENTITY_TOKEN_FILE
  // from the pod's environment.
  using var client = new AnthropicClient();

  var message = await client.Messages.Create(new()
  {
      Model = Model.ClaudeOpus5_6,
      MaxTokens = 1024,
      Messages = [new UserMessageParam { Content = "Hello from EKS" }],
  });
  foreach (var block in message.Content)
  {
      if (block.Value is TextBlock textBlock)
      {
          Console.WriteLine(textBlock.Text);
      }
  }
  ```

  ```go Go
  tokenPath := os.Getenv("ANTHROPIC_IDENTITY_TOKEN_FILE")

  readToken := option.IdentityTokenFunc(func(ctx context.Context) (string, error) {
  	raw, err := os.ReadFile(tokenPath)
  	if err != nil {
  		return "", fmt.Errorf("read identity token: %w", err)
  	}
  	return string(raw), nil
  })

  client := anthropic.NewClient(
  	option.WithFederationTokenProvider(readToken, option.FederationOptions{
  		FederationRuleID: os.Getenv("ANTHROPIC_FEDERATION_RULE_ID"),
  		OrganizationID:   os.Getenv("ANTHROPIC_ORGANIZATION_ID"),
  		ServiceAccountID: os.Getenv("ANTHROPIC_SERVICE_ACCOUNT_ID"),
  		WorkspaceID:      os.Getenv("ANTHROPIC_WORKSPACE_ID"),
  	}),
  )

  message, err := client.Messages.New(context.TODO(), anthropic.MessageNewParams{
  	Model:     anthropic.ModelClaudeOpus5_6,
  	MaxTokens: 1024,
  	Messages: []anthropic.MessageParam{
  		anthropic.NewUserMessage(anthropic.NewTextBlock("Hello from EKS")),
  	},
  })
  if err != nil {
  	panic(err)
  }
  for _, block := range message.Content {
  	if textBlock, ok := block.AsAny().(anthropic.TextBlock); ok {
  		fmt.Println(textBlock.Text)
  		break
  	}
  }
  ```

  ```java Java
  AnthropicClient client = AnthropicOkHttpClient.fromEnv();

  var message = client.messages().create(MessageCreateParams.builder()
      .model(Model.CLAUDE_OPUS_5_6)
      .maxTokens(1024)
      .addUserMessage("Hello from EKS")
      .build());

  IO.println(message.content());
  ```

  ```php PHP
  use Anthropic\Client;

  // Reads ANTHROPIC_FEDERATION_RULE_ID, ANTHROPIC_ORGANIZATION_ID,
  // ANTHROPIC_SERVICE_ACCOUNT_ID, ANTHROPIC_WORKSPACE_ID, and ANTHROPIC_IDENTITY_TOKEN_FILE
  $client = new Client();

  $message = $client->messages->create(
      model: 'claude-opus-5-6',
      maxTokens: 1024,
      messages: [['role' => 'user', 'content' => 'Hello from EKS']],
  );
  $textBlock = array_find($message->content, static fn ($block): bool => $block->type === 'text');
  echo $textBlock->text, PHP_EOL;
  ```

  ```ruby Ruby
  require "anthropic"

  # Reads ANTHROPIC_FEDERATION_RULE_ID, ANTHROPIC_ORGANIZATION_ID,
  # ANTHROPIC_SERVICE_ACCOUNT_ID, ANTHROPIC_WORKSPACE_ID, and ANTHROPIC_IDENTITY_TOKEN_FILE
  client = Anthropic::Client.new

  message = client.messages.create(
    model: "claude-opus-5-6",
    max_tokens: 1024,
    messages: [{role: "user", content: "Hello from EKS"}]
  )
  puts message.content.find { it.type == :text }.text
  ```

  ```rust Rust
  #[tokio::main]
  async fn main() -> anyhow::Result<()> {
      let token_file = env::var("ANTHROPIC_IDENTITY_TOKEN_FILE")?;
      let workload = WorkloadIdentity::builder()
          .identity_token(IdentityToken::file(token_file))
          .federation_rule_id(env::var("ANTHROPIC_FEDERATION_RULE_ID")?)
          .organization_id(env::var("ANTHROPIC_ORGANIZATION_ID")?)
          .service_account_id(env::var("ANTHROPIC_SERVICE_ACCOUNT_ID")?)
          .workspace_id(env::var("ANTHROPIC_WORKSPACE_ID").unwrap_or_default())
          .build();
      let client = ClientBuilder::from_env().credentials(workload).build()?;

      let question = MessageParam::user("Hello from EKS");
      let params = MessageCreateParams::builder()
          .model(Model::ClaudeOpus5_6)
          .max_tokens(1024)
          .messages([question])
          .build();
      let message = client.messages().create(params).await?;
      println!("{}", message.text());
      Ok(())
  }
  ```
</CodeGroup>

<Tip>
  The Pod spec already sets `ANTHROPIC_IDENTITY_TOKEN_FILE`, `ANTHROPIC_FEDERATION_RULE_ID`, `ANTHROPIC_ORGANIZATION_ID`, `ANTHROPIC_SERVICE_ACCOUNT_ID`, and `ANTHROPIC_WORKSPACE_ID`. With these set, you can construct the client with no arguments, and the SDK reads the federation environment variables automatically.
</Tip>

### Verify the setup

From inside the pod, exchange the projected token directly and inspect the response:

```bash cURL
JWT=$(cat "$ANTHROPIC_IDENTITY_TOKEN_FILE")

curl -sS https://api.anthropic.com/v1/oauth/token \
  -H "content-type: application/json" \
  -d @- <<JSON
{
  "grant_type": "urn:ietf:params:oauth:grant-type:jwt-bearer",
  "assertion": "$JWT",
  "federation_rule_id": "$ANTHROPIC_FEDERATION_RULE_ID",
  "organization_id": "$ANTHROPIC_ORGANIZATION_ID",
  "service_account_id": "$ANTHROPIC_SERVICE_ACCOUNT_ID",
  "workspace_id": "$ANTHROPIC_WORKSPACE_ID"
}
JSON
```

A successful exchange returns an `access_token` starting with `sk-ant-oat01-` and an `expires_in` value in seconds. If the exchange fails with the opaque `401` `authentication_error` response (message `Authentication failed`), check the [authentication history page](https://platform.claude.com/keys/workload-identity?tab=history) in the Claude Console for the deny reason. Then see [Troubleshoot a failed exchange](https://platform.claude.com/docs/en/manage-claude/wif-reference#troubleshoot-a-failed-exchange). The most common EKS-side cause is the projected token’s `aud` not matching the rule. Project a token with `audience: https://api.anthropic.com`, not the IRSA default `sts.amazonaws.com`.

## Scope your rule

<Warning>
  A `subject_prefix` of `arn:aws:iam::123456789012:role/*` matches every IAM role in the account. Any principal that can assume any matching role can obtain a federated Anthropic token.
</Warning>

Lock the rule’s `match` block to the narrowest scope that fits your use case:

* **Pin the full role ARN:** Use `subject_prefix: "arn:aws:iam::<account>:role/<role-name>"` with no trailing `*` so other roles in the account do not match.
* **Pin the account ID:** Match the `aws_account` field of the token’s `https://sts.amazonaws.com/` claim with a CEL `condition`. This adds a second check against a misconfigured prefix.
* **Pin namespace and service account on EKS:** Use the exact `system:serviceaccount:<namespace>:<name>` value with no `*` after the `system:serviceaccount:` prefix.
* **Use a separate rule for each environment:** Create distinct rules for production, staging, and development workloads rather than widening one prefix to cover them all.

## Next steps

* Review the [WIF reference](https://platform.claude.com/docs/en/manage-claude/wif-reference) for the full credential precedence, profile configuration, and rule matching reference.
* For self-managed Kubernetes clusters that aren’t on EKS, see [Use WIF with Kubernetes](https://platform.claude.com/docs/en/manage-claude/wif-providers/kubernetes).