---
title: Use WIF with GitHub Actions
url: https://platform.claude.com/docs/en/manage-claude/wif-providers/github-actions
description: Authenticate GitHub Actions workflows to the Claude API with short-lived identity tokens.
---

Every GitHub Actions workflow run can request a signed identity token from GitHub’s hosted issuer at `https://token.actions.githubusercontent.com`. With Workload Identity Federation (WIF), your workflow exchanges that token for a short-lived Anthropic access token. Your CI jobs then call the Claude API with that access token.

The token’s `sub` claim encodes the repository and trigger context. For a push to a branch it has the form `repo:<owner>/<repo>:ref:refs/heads/<branch>`. Pull-request runs use `repo:<owner>/<repo>:pull_request`, and environment-gated deployments use `repo:<owner>/<repo>:environment:<name>`. Your federation rule matches against this claim (and others, such as `repository_owner` and `ref`) to determine which workflow runs can authenticate.

## Prerequisites

* Familiarity with [WIF concepts](https://platform.claude.com/docs/en/manage-claude/workload-identity-federation#concepts): service accounts, federation issuers, and federation rules.
* A GitHub repository where you can edit workflow files and grant the `id-token: write` permission.
* Permission to create service accounts, federation issuers, and federation rules in the Claude Console for your Anthropic organization.
* Your Anthropic organization ID. You can find it on the [Organization](https://platform.claude.com/settings/organization) page (`platform.claude.com/settings/organization`) in the Claude Console.

## Configure your workflow

GitHub only issues an identity token to jobs that explicitly request it. Add the `id-token: write` permission at the workflow or job level:

```yaml
permissions:
  id-token: write
  contents: read
```

Inside the job, the runner exposes two environment variables: `ACTIONS_ID_TOKEN_REQUEST_URL` and `ACTIONS_ID_TOKEN_REQUEST_TOKEN`. Call the request URL with the request token as a bearer credential and your chosen audience as a query parameter. Then write the returned JSON Web Token (JWT) to a file:

```yaml
- name: Fetch GitHub OIDC token
  run: |
    curl -sS -H "Authorization: Bearer $ACTIONS_ID_TOKEN_REQUEST_TOKEN" \
      "$ACTIONS_ID_TOKEN_REQUEST_URL&audience=https://api.anthropic.com" \
      | jq -r .value > /tmp/gha-jwt
```

If you prefer JavaScript, `actions/github-script` exposes the same capability through `core.getIDToken(audience)`:

```yaml
- name: Fetch GitHub OIDC token
  uses: actions/github-script@v8
  with:
    script: |
      const fs = require('fs');
      const token = await core.getIDToken('https://api.anthropic.com');
      fs.writeFileSync('/tmp/gha-jwt', token);
```

The decoded token carries claims that describe the workflow run. Your federation rule matches against these:

```json
{
  "iss": "https://token.actions.githubusercontent.com",
  "sub": "repo:your-org/your-repo:ref:refs/heads/main",
  "aud": "https://api.anthropic.com",
  "repository": "your-org/your-repo",
  "repository_owner": "your-org",
  "ref": "refs/heads/main",
  "sha": "abc123...",
  "workflow": "CI",
  "actor": "octocat",
  "event_name": "push"
}
```

See [GitHub’s OIDC subject claim reference](https://docs.github.com/en/actions/deployment/security-hardening-your-deployments/about-security-hardening-with-openid-connect#example-subject-claims) for the full list of `sub` formats.

## Configure Anthropic

In the Claude Console, go to the [Workload identity](https://platform.claude.com/keys/workload-identity) page (`platform.claude.com/keys/workload-identity`), click **Connect workload**, and select the **GitHub Actions** tile. The wizard walks you through registering the issuer, creating a service account, and creating a federation rule.

The wizard creates these resources for you. Use the following values whether you enter them in the wizard or send them to the [Admin API](https://platform.claude.com/docs/en/manage-claude/wif-admin-api):

**Federation issuer:** GitHub publishes its OIDC discovery document and JWKS publicly, so use discovery mode. Anthropic refreshes the keys automatically when GitHub rotates them.

```json
{
  "name": "github-actions",
  "issuer_url": "https://token.actions.githubusercontent.com",
  "jwks": { "type": "discovery" }
}
```

**Federation rule:** Match only the workflow runs you intend to trust. See [Restrict which workflows can authenticate](https://platform.claude.com/docs/en/manage-claude/wif-providers/github-actions#restrict-which-workflows-can-authenticate) for how to scope these claims safely.

```json
{
  "name": "gha-main",
  "issuer_id": "fdis_...",
  "match": {
    "subject_prefix": "repo:your-org/your-repo:ref:refs/heads/main",
    "audience": "https://api.anthropic.com",
    "claims": {
      "repository_owner": "your-org"
    }
  },
  "target": {
    "type": "service_account",
    "service_account_id": "svac_..."
  },
  "workspace_id": "wrkspc_...",
  "oauth_scope": "workspace:developer",
  "token_lifetime_seconds": 600
}
```

Be as specific as the workload allows. Loosen `subject_prefix` to `repo:your-org/your-repo:*` (paired with a `claims.ref` constraint) only if the rule must match multiple event types from the same repository. The trailing segment of `sub` varies among `ref:...`, `environment:...`, and `pull_request` events.

## Acquire and use a token

Set the federation environment variables on the job, and write GitHub’s OIDC token to the file that `ANTHROPIC_IDENTITY_TOKEN_FILE` names:

```yaml
name: Call Claude
on: push

permissions:
  id-token: write
  contents: read

jobs:
  call-claude:
    runs-on: ubuntu-latest
    env:
      ANTHROPIC_FEDERATION_RULE_ID: fdrl_...
      ANTHROPIC_ORGANIZATION_ID: 00000000-0000-0000-0000-000000000000
      ANTHROPIC_SERVICE_ACCOUNT_ID: svac_...
      ANTHROPIC_WORKSPACE_ID: wrkspc_...  # required when the rule covers multiple workspaces
      ANTHROPIC_IDENTITY_TOKEN_FILE: /tmp/gha-jwt
    steps:
      - uses: actions/checkout@v5
      - name: Fetch GitHub OIDC token
        run: |
          curl -sS -H "Authorization: Bearer $ACTIONS_ID_TOKEN_REQUEST_TOKEN" \
            "$ACTIONS_ID_TOKEN_REQUEST_URL&audience=https://api.anthropic.com" \
            | jq -r .value > "$ANTHROPIC_IDENTITY_TOKEN_FILE"
      - name: Run your script
        run: |
          pip install anthropic
          python your_script.py
```

Then call the Claude API from your script. An SDK client that you create without credentials reads `ANTHROPIC_IDENTITY_TOKEN_FILE`, exchanges the JWT on the first request, and refreshes the access token automatically before it expires.

<CodeGroup>
  ```bash cURL
  JWT=$(cat /tmp/gha-jwt)

  ACCESS_TOKEN=$(curl -sS https://api.anthropic.com/v1/oauth/token \
    -H "content-type: application/json" \
    -d @- <<JSON | jq -r .access_token
  {
    "grant_type": "urn:ietf:params:oauth:grant-type:jwt-bearer",
    "assertion": "$JWT",
    "federation_rule_id": "$ANTHROPIC_FEDERATION_RULE_ID",
    "organization_id": "$ANTHROPIC_ORGANIZATION_ID",
    "service_account_id": "$ANTHROPIC_SERVICE_ACCOUNT_ID",
    "workspace_id": "$ANTHROPIC_WORKSPACE_ID"
  }
  JSON
  )

  curl https://api.anthropic.com/v1/messages \
    -H "authorization: Bearer $ACCESS_TOKEN" \
    -H "anthropic-version: 2026-10-21" \
    -H "content-type: application/json" \
    -d '{
      "model": "claude-opus-5-6",
      "max_tokens": 1024,
      "messages": [{"role": "user", "content": "Hello, Claude"}]
    }'
  ```

  ```bash CLI
  # Reads ANTHROPIC_FEDERATION_RULE_ID, ANTHROPIC_ORGANIZATION_ID,
  # ANTHROPIC_SERVICE_ACCOUNT_ID, and ANTHROPIC_IDENTITY_TOKEN_FILE
  # from the job environment.
  # For a rule enabled for all workspaces or more than one, set ANTHROPIC_PROFILE
  # to a federation profile that sets workspace_id.
  ant messages create \
    --model claude-opus-5-6 \
    --max-tokens 1024 \
    --message '{role: user, content: "Hello, Claude"}'
  ```

  ```python Python
  import anthropic

  # Reads ANTHROPIC_FEDERATION_RULE_ID, ANTHROPIC_ORGANIZATION_ID,
  # ANTHROPIC_SERVICE_ACCOUNT_ID, ANTHROPIC_WORKSPACE_ID, and ANTHROPIC_IDENTITY_TOKEN_FILE
  # from the job environment.
  client = anthropic.Anthropic()

  message = client.messages.create(
      model="claude-opus-5-6",
      max_tokens=1024,
      messages=[{"role": "user", "content": "Hello, Claude"}],
  )
  print(next(block.text for block in message.content if block.type == "text"))
  ```

  ```typescript TypeScript
  import Anthropic from "@anthropic-ai/sdk";

  // Reads ANTHROPIC_FEDERATION_RULE_ID, ANTHROPIC_ORGANIZATION_ID,
  // ANTHROPIC_SERVICE_ACCOUNT_ID, ANTHROPIC_WORKSPACE_ID, and ANTHROPIC_IDENTITY_TOKEN_FILE
  // from the job environment.
  const client = new Anthropic();

  const message = await client.messages.create({
    model: "claude-opus-5-6",
    max_tokens: 1024,
    messages: [{ role: "user", content: "Hello, Claude" }]
  });
  for (const block of message.content) {
    if (block.type === "text") {
      console.log(block.text);
    }
  }
  ```

  ```csharp C#
  // Reads ANTHROPIC_FEDERATION_RULE_ID, ANTHROPIC_ORGANIZATION_ID,
  // ANTHROPIC_SERVICE_ACCOUNT_ID, ANTHROPIC_WORKSPACE_ID, and ANTHROPIC_IDENTITY_TOKEN_FILE
  // from the job environment.
  using var client = new AnthropicClient();

  var message = await client.Messages.Create(new()
  {
      Model = Model.ClaudeOpus5_6,
      MaxTokens = 1024,
      Messages = [new UserMessageParam { Content = "Hello, Claude" }],
  });
  foreach (var block in message.Content)
  {
      if (block.Value is TextBlock textBlock)
      {
          Console.WriteLine(textBlock.Text);
      }
  }
  ```

  ```go Go
  // Reads ANTHROPIC_FEDERATION_RULE_ID, ANTHROPIC_ORGANIZATION_ID,
  // ANTHROPIC_SERVICE_ACCOUNT_ID, ANTHROPIC_WORKSPACE_ID, and ANTHROPIC_IDENTITY_TOKEN_FILE
  // from the job environment.
  client := anthropic.NewClient()

  message, err := client.Messages.New(context.TODO(), anthropic.MessageNewParams{
  	Model:     anthropic.ModelClaudeOpus5_6,
  	MaxTokens: 1024,
  	Messages: []anthropic.MessageParam{
  		anthropic.NewUserMessage(anthropic.NewTextBlock("Hello, Claude")),
  	},
  })
  if err != nil {
  	panic(err)
  }
  for _, block := range message.Content {
  	if textBlock, ok := block.AsAny().(anthropic.TextBlock); ok {
  		fmt.Println(textBlock.Text)
  		break
  	}
  }
  ```

  ```java Java
  AnthropicClient client = AnthropicOkHttpClient.fromEnv();

  var message = client.messages().create(MessageCreateParams.builder()
      .model(Model.CLAUDE_OPUS_5_6)
      .maxTokens(1024)
      .addUserMessage("Hello, Claude")
      .build());

  IO.println(message.content());
  ```

  ```php PHP
  use Anthropic\Client;

  // Reads ANTHROPIC_FEDERATION_RULE_ID, ANTHROPIC_ORGANIZATION_ID,
  // ANTHROPIC_SERVICE_ACCOUNT_ID, ANTHROPIC_WORKSPACE_ID, and ANTHROPIC_IDENTITY_TOKEN_FILE
  // from the job environment.
  $client = new Client();

  $message = $client->messages->create(
      model: 'claude-opus-5-6',
      maxTokens: 1024,
      messages: [['role' => 'user', 'content' => 'Hello, Claude']],
  );
  $textBlock = array_find($message->content, static fn ($block): bool => $block->type === 'text');
  echo $textBlock->text, PHP_EOL;
  ```

  ```ruby Ruby
  require "anthropic"

  # Reads ANTHROPIC_FEDERATION_RULE_ID, ANTHROPIC_ORGANIZATION_ID,
  # ANTHROPIC_SERVICE_ACCOUNT_ID, ANTHROPIC_WORKSPACE_ID, and ANTHROPIC_IDENTITY_TOKEN_FILE
  # from the job environment.
  client = Anthropic::Client.new

  message = client.messages.create(
    model: "claude-opus-5-6",
    max_tokens: 1024,
    messages: [{role: "user", content: "Hello, Claude"}]
  )
  puts message.content.find { it.type == :text }.text
  ```

  ```rust Rust
  // Reads ANTHROPIC_FEDERATION_RULE_ID, ANTHROPIC_ORGANIZATION_ID,
  // ANTHROPIC_SERVICE_ACCOUNT_ID, ANTHROPIC_WORKSPACE_ID, and ANTHROPIC_IDENTITY_TOKEN_FILE
  // from the job environment.
  let client = anthropic::Client::from_env()?;

  let question = MessageParam::user("Hello, Claude");
  let params = MessageCreateParams::new(Model::ClaudeOpus5_6, [question], 1024);
  let message = client.messages().create(params).await?;
  println!("{}", message.text());
  ```
</CodeGroup>

Each GitHub-issued identity token expires roughly 5 minutes after issuance. The token-request endpoint (`ACTIONS_ID_TOKEN_REQUEST_URL`) stays valid for the entire job, so you can fetch a fresh token at any point. The SDK exchanges the token on first use and caches the resulting Anthropic access token. On each refresh, the SDK rereads `ANTHROPIC_IDENTITY_TOKEN_FILE`. For jobs that run longer than the Anthropic token’s lifetime, rerun the fetch step periodically (or wrap it in a background loop) to keep the file current. Alternatively, except in Java, pass the SDK a token provider that calls `ACTIONS_ID_TOKEN_REQUEST_URL` directly instead of using the file path.

## Verify the setup

A successful exchange returns an `access_token` starting with `sk-ant-oat01-` and an `expires_in` value in seconds. A denied exchange returns an opaque `401` `authentication_error` with the fixed message `Authentication failed`, whichever check failed. In most cases, the attempt’s entry on the [authentication history page](https://platform.claude.com/keys/workload-identity?tab=history) in the Claude Console shows the deny reason. [Troubleshoot a failed exchange](https://platform.claude.com/docs/en/manage-claude/wif-reference#troubleshoot-a-failed-exchange) walks through the checks in order. The most common GitHub Actions-side cause is a `sub` claim format that doesn’t match, because its trailing segment varies among `ref:...`, `environment:...`, and `pull_request` events. The history entry then shows the reason `match_subject_prefix`.

## Restrict which workflows can authenticate

<Warning>
  A `subject_prefix` of `repo:your-org/*` alone matches every repository in your organization, and without a `ref` constraint it also matches `pull_request` runs triggered from forks. Anyone who can open a pull request against a matching repository could obtain a federated Anthropic token.
</Warning>

Lock the rule’s `match` block to the narrowest scope that fits your use case:

* **Pin to a single repository:** Use `subject_prefix: "repo:your-org/your-repo:*"` so other repositories in the organization do not match.
* **Pin to a protected branch:** Add `"ref": "refs/heads/main"` (or your release branch) under `claims` so pull-request runs and feature branches do not match.
* **Pin the owner explicitly:** Add `"repository_owner": "your-org"` under `claims` as a defense-in-depth check against `sub` parsing edge cases.
* **Pin to a deployment environment:** For deploy jobs, match `subject_prefix: "repo:your-org/your-repo:environment:production"` and gate that environment with required reviewers in GitHub.

## Next steps

* [Workload Identity Federation](https://platform.claude.com/docs/en/manage-claude/workload-identity-federation): full setup walkthrough, environment variables, and credential precedence.
* [Authentication](https://platform.claude.com/docs/en/manage-claude/authentication): how federation compares to API keys.