---
title: Use WIF with Google Cloud
url: https://platform.claude.com/docs/en/manage-claude/wif-providers/gcp
description: Federate Google Cloud workloads (Cloud Run, Cloud Functions, App Engine, GCE, GKE) to the Claude API using Google-signed identity tokens.
---

Any Google Cloud compute environment with access to the instance metadata server can request a Google-signed identity token for its attached service account. These environments include Cloud Run, Cloud Functions, App Engine, Compute Engine (GCE), and Google Kubernetes Engine (GKE) with Workload Identity. The token’s issuer is `https://accounts.google.com`, and Anthropic can validate it directly through standard OpenID Connect (OIDC) discovery, with no extra Google Cloud configuration required.

This guide shows how to register the Google issuer with Anthropic and bind a Google service account to an Anthropic service account. It then shows how to have your workload exchange its identity token for a short-lived Claude API access token.

If you use Claude Models on Google Cloud (Anthropic managed), you don’t need this setup. Authenticate with [Google Cloud credentials](https://platform.claude.com/docs/en/build-with-claude/claude-models-on-google-cloud/anthropic-managed#authentication) instead.

## Prerequisites

* Familiarity with [Workload Identity Federation (WIF) concepts](https://platform.claude.com/docs/en/manage-claude/workload-identity-federation#concepts): service accounts, federation issuers, and federation rules.
* A Google Cloud project with a workload running on Cloud Run, Cloud Functions, App Engine, Compute Engine, or GKE.
* A user-managed Google service account attached to that workload (not the Compute Engine default service account).
* Permission to create service accounts, federation issuers, and federation rules in the Claude Console for your Anthropic organization.

## Configure Google Cloud

Google issues identity tokens automatically to any workload with an attached service account. There is nothing to enable on the Google side beyond attaching the right service account, but the steps differ slightly between standard compute and GKE.

<Tabs>
  <Tab title="Cloud Run, Cloud Functions, App Engine, GCE">
    Attach a dedicated service account to your service or instance:

    ```bash
    gcloud run deploy my-service \
      --service-account inference-worker@my-project.iam.gserviceaccount.com
    ```

    Inside the workload, the metadata server returns a signed identity token on demand. Request it with the `audience` you intend to register on the Anthropic side, and include `format=full` so the response carries the `email` claim:

    ```text wrap
    GET http://metadata.google.internal/computeMetadata/v1/instance/service-accounts/default/identity?audience=https://api.anthropic.com&format=full
    Metadata-Flavor: Google
    ```

    Or, with the gcloud CLI:

    ```bash
    gcloud auth print-identity-token \
      --audiences="https://api.anthropic.com" \
      --include-email
    ```

    For the SDK equivalents, see [Acquire and use the token](https://platform.claude.com/docs/en/manage-claude/wif-providers/gcp#acquire-and-use-the-token).

    The decoded token payload looks like this:

    ```json
    {
      "iss": "https://accounts.google.com",
      "aud": "https://api.anthropic.com",
      "sub": "104892...",
      "azp": "104892...",
      "email": "inference-worker@my-project.iam.gserviceaccount.com",
      "email_verified": true,
      "exp": 1775527120
    }
    ```

    The `sub` claim is the Google service account’s opaque numeric unique ID. The `email` claim is the human-readable service account address. Match on both `sub` and `email` in your federation rule.
  </Tab>

  <Tab title="GKE with Workload Identity">
    Enable [GKE Workload Identity](https://cloud.google.com/kubernetes-engine/docs/how-to/workload-identity) on your cluster and bind your Kubernetes service account to a Google service account with the `iam.gke.io/gcp-service-account` annotation:

    ```yaml
    apiVersion: v1
    kind: ServiceAccount
    metadata:
      name: inference-worker
      namespace: prod
      annotations:
        iam.gke.io/gcp-service-account: inference-worker@my-project.iam.gserviceaccount.com
    ```

    With this binding in place, the GKE metadata server returns a Google-signed token identical to the Cloud Run and GCE case. The `https://accounts.google.com` issuer, the `email` claim, and the fetch URL are all the same. Configure Anthropic exactly as in the next section.

    A `format=full` token from GKE also includes the `google.compute_engine.project_id`, `google.compute_engine.zone`, and `google.compute_engine.instance_name` claims. To scope access to a specific cluster or node pool, reference these claims in a federation rule’s `condition` matcher, a Common Expression Language (CEL) expression such as `claims.google.compute_engine.project_id == "my-project"`.

    <Note>
      You do not have to bind Kubernetes service accounts to Google service accounts. GKE pods can instead use the cluster’s own OIDC issuer (`https://container.googleapis.com/v1/projects/PROJECT/locations/REGION/clusters/CLUSTER`) with a projected `serviceAccountToken` volume. That path uses a cluster-specific issuer rather than `accounts.google.com`. See [Use WIF with Kubernetes](https://platform.claude.com/docs/en/manage-claude/wif-providers/kubernetes) for that pattern.
    </Note>
  </Tab>
</Tabs>

## Configure Anthropic

In the Claude Console, go to the [Workload identity](https://platform.claude.com/keys/workload-identity) page (`platform.claude.com/keys/workload-identity`), click **Connect workload**, and select the **Google Cloud** tile. The wizard walks you through registering the issuer, creating a service account, and creating a federation rule.

The wizard creates these resources for you. Use the following values whether you enter them in the wizard or send them to the [Admin API](https://platform.claude.com/docs/en/manage-claude/wif-admin-api):

**Federation issuer:** Google publishes its OIDC discovery document publicly, so use discovery mode. This single issuer covers every Google Cloud surface (Cloud Run, GCE, Cloud Functions, App Engine, and GKE with Workload Identity). Differentiate workloads with rules, not issuers.

```json
{
  "name": "gcp",
  "issuer_url": "https://accounts.google.com",
  "jwks": { "type": "discovery" }
}
```

**Federation rule:** Match on both the `sub` and `email` claims. `email` is the readable service account address. `sub` is the service account’s numeric unique ID, which Google never reuses. Pinning it protects the rule if someone deletes the service account and later creates a new one with the same email. Find the unique ID with `gcloud iam service-accounts describe inference-worker@my-project.iam.gserviceaccount.com --format='value(uniqueId)'`.

```json
{
  "name": "gcp-inference-worker",
  "issuer_id": "fdis_...",
  "match": {
    "audience": "https://api.anthropic.com",
    "claims": {
      "sub": "104892101234567890123",
      "email": "inference-worker@my-project.iam.gserviceaccount.com"
    }
  },
  "target": {
    "type": "service_account",
    "service_account_id": "svac_..."
  },
  "workspace_id": "wrkspc_...",
  "oauth_scope": "workspace:developer",
  "token_lifetime_seconds": 600
}
```

## Acquire and use the token

Inside your Google Cloud workload, fetch the identity token from the metadata server. Then, exchange it at `POST /v1/oauth/token` and call the Claude API with the returned access token. The SDK handles the exchange and refresh loop for you when you supply `identity_token_provider` (typescript: `identityTokenProvider`; php: `identityProvider`; csharp: `IdentityTokenProvider`; go: `option.WithFederationTokenProvider()`; java: `IdentityTokenConfig`; rust: `.identity_token()`), as shown in the following examples. Where that option takes a token provider, pass one that returns a fresh identity token from the metadata server.

<CodeGroup>
  ```bash cURL
  # Fetch the Google-signed identity token from the metadata server
  JWT=$(curl -sS -H "Metadata-Flavor: Google" \
    "http://metadata.google.internal/computeMetadata/v1/instance/service-accounts/default/identity?audience=https://api.anthropic.com&format=full")

  # Exchange it for an Anthropic access token
  RESPONSE=$(curl -sS https://api.anthropic.com/v1/oauth/token \
    -H "content-type: application/json" \
    -d @- <<JSON
  {
    "grant_type": "urn:ietf:params:oauth:grant-type:jwt-bearer",
    "assertion": "$JWT",
    "federation_rule_id": "$ANTHROPIC_FEDERATION_RULE_ID",
    "organization_id": "$ANTHROPIC_ORGANIZATION_ID",
    "service_account_id": "$ANTHROPIC_SERVICE_ACCOUNT_ID",
    "workspace_id": "$ANTHROPIC_WORKSPACE_ID"
  }
  JSON
  )
  ACCESS_TOKEN=$(jq -r .access_token <<<"$RESPONSE")

  # Call the Claude API
  curl -sS https://api.anthropic.com/v1/messages \
    -H "authorization: Bearer $ACCESS_TOKEN" \
    -H "anthropic-version: 2026-10-21" \
    -H "content-type: application/json" \
    -d '{
      "model": "claude-opus-5-6",
      "max_tokens": 1024,
      "messages": [{"role": "user", "content": "Hello from Cloud Run"}]
    }'
  ```

  ```bash CLI
  # Write the Google-signed identity token to a file the CLI can read
  export ANTHROPIC_IDENTITY_TOKEN_FILE=$(mktemp)
  curl -sS -H "Metadata-Flavor: Google" \
    "http://metadata.google.internal/computeMetadata/v1/instance/service-accounts/default/identity?audience=https://api.anthropic.com&format=full" \
    > "$ANTHROPIC_IDENTITY_TOKEN_FILE"

  # ANTHROPIC_FEDERATION_RULE_ID, ANTHROPIC_ORGANIZATION_ID, and
  # ANTHROPIC_SERVICE_ACCOUNT_ID are read from the environment.
  # For a rule enabled for all workspaces or more than one, set ANTHROPIC_PROFILE
  # to a federation profile that sets workspace_id.
  ant messages create \
    --model claude-opus-5-6 \
    --max-tokens 1024 \
    --message '{role: user, content: "Hello from Cloud Run"}'
  ```

  ```python Python
  import os
  import anthropic
  import google.auth.transport.requests
  import google.oauth2.id_token
  from anthropic import WorkloadIdentityCredentials

  AUDIENCE = "https://api.anthropic.com"


  def fetch_google_identity_token() -> str:
      request = google.auth.transport.requests.Request()
      return google.oauth2.id_token.fetch_id_token(request, AUDIENCE)


  client = anthropic.Anthropic(
      credentials=WorkloadIdentityCredentials(
          identity_token_provider=fetch_google_identity_token,
          federation_rule_id=os.environ["ANTHROPIC_FEDERATION_RULE_ID"],
          organization_id=os.environ["ANTHROPIC_ORGANIZATION_ID"],
          service_account_id=os.environ["ANTHROPIC_SERVICE_ACCOUNT_ID"],
          workspace_id=os.environ.get("ANTHROPIC_WORKSPACE_ID"),
      ),
  )

  message = client.messages.create(
      model="claude-opus-5-6",
      max_tokens=1024,
      messages=[{"role": "user", "content": "Hello from Cloud Run"}],
  )
  print(next(block.text for block in message.content if block.type == "text"))
  ```

  ```typescript TypeScript
  import Anthropic from "@anthropic-ai/sdk";
  import { oidcFederationProvider } from "@anthropic-ai/sdk/lib/credentials/oidc-federation";

  const METADATA_URL =
    "http://metadata.google.internal/computeMetadata/v1/instance/service-accounts/default/identity?audience=https://api.anthropic.com&format=full";

  async function fetchGoogleIdentityToken(): Promise<string> {
    const response = await fetch(METADATA_URL, {
      headers: { "Metadata-Flavor": "Google" }
    });
    return response.text();
  }

  const client = new Anthropic({
    credentials: oidcFederationProvider({
      identityTokenProvider: fetchGoogleIdentityToken,
      federationRuleId: process.env.ANTHROPIC_FEDERATION_RULE_ID!,
      organizationId: process.env.ANTHROPIC_ORGANIZATION_ID!,
      serviceAccountId: process.env.ANTHROPIC_SERVICE_ACCOUNT_ID,
      workspaceId: process.env.ANTHROPIC_WORKSPACE_ID,
      baseURL: "https://api.anthropic.com",
      fetch
    })
  });

  const message = await client.messages.create({
    model: "claude-opus-5-6",
    max_tokens: 1024,
    messages: [{ role: "user", content: "Hello from Cloud Run" }]
  });
  for (const block of message.content) {
    if (block.type === "text") {
      console.log(block.text);
    }
  }
  ```

  ```csharp C#
  using Anthropic.Credentials;
  // ...

  var credentials = new WorkloadIdentityCredentials(new WorkloadIdentityOptions
  {
      FederationRuleId = Environment.GetEnvironmentVariable("ANTHROPIC_FEDERATION_RULE_ID")!,
      OrganizationId = Environment.GetEnvironmentVariable("ANTHROPIC_ORGANIZATION_ID"),
      ServiceAccountId = Environment.GetEnvironmentVariable("ANTHROPIC_SERVICE_ACCOUNT_ID"),
      WorkspaceId = Environment.GetEnvironmentVariable("ANTHROPIC_WORKSPACE_ID"),
      IdentityTokenProvider = new MetadataTokenProvider(),
  });
  using var client = new AnthropicClient(new ClientOptions { Credentials = credentials });

  var message = await client.Messages.Create(new()
  {
      Model = Model.ClaudeOpus5_6,
      MaxTokens = 1024,
      Messages = [new UserMessageParam { Content = "Hello from Cloud Run" }],
  });
  foreach (var block in message.Content)
  {
      if (block.Value is TextBlock textBlock)
      {
          Console.WriteLine(textBlock.Text);
      }
  }

  class MetadataTokenProvider : IIdentityTokenProvider
  {
      private const string METADATA_URL =
          "http://metadata.google.internal/computeMetadata/v1/instance/service-accounts/default/identity?audience=https://api.anthropic.com&format=full";

      private static readonly HttpClient httpClient = new()
      {
          DefaultRequestHeaders = { { "Metadata-Flavor", "Google" } },
      };

      public async Task<string> GetIdentityTokenAsync(CancellationToken ct = default)
      {
          return await httpClient.GetStringAsync(METADATA_URL, ct);
      }
  }
  ```

  ```go Go
  const audience = "https://api.anthropic.com"

  googleIDToken := func(ctx context.Context) (string, error) {
  	creds, err := idtoken.NewCredentials(&idtoken.Options{Audience: audience})
  	if err != nil {
  		return "", err
  	}
  	tok, err := creds.Token(ctx)
  	if err != nil {
  		return "", err
  	}
  	return tok.Value, nil
  }

  client := anthropic.NewClient(
  	option.WithFederationTokenProvider(googleIDToken, option.FederationOptions{
  		FederationRuleID: os.Getenv("ANTHROPIC_FEDERATION_RULE_ID"),
  		OrganizationID:   os.Getenv("ANTHROPIC_ORGANIZATION_ID"),
  		ServiceAccountID: os.Getenv("ANTHROPIC_SERVICE_ACCOUNT_ID"),
  		WorkspaceID:      os.Getenv("ANTHROPIC_WORKSPACE_ID"),
  	}),
  )

  message, err := client.Messages.New(context.TODO(), anthropic.MessageNewParams{
  	Model:     anthropic.ModelClaudeOpus5_6,
  	MaxTokens: 1024,
  	Messages: []anthropic.MessageParam{
  		anthropic.NewUserMessage(anthropic.NewTextBlock("Hello from Cloud Run")),
  	},
  })
  if err != nil {
  	panic(err)
  }
  for _, block := range message.Content {
  	if textBlock, ok := block.AsAny().(anthropic.TextBlock); ok {
  		fmt.Println(textBlock.Text)
  		break
  	}
  }
  ```

  ```java Java
  import com.anthropic.config.AuthenticationConfig;
  import com.anthropic.config.AuthenticationType;
  import com.anthropic.config.IdentityTokenConfig;
  import com.anthropic.config.InMemoryProfileConfigProvider;
  import com.anthropic.config.ProfileConfig;
  // ...
  import java.net.URI;
  import java.net.http.HttpClient;
  import java.net.http.HttpRequest;
  import java.net.http.HttpResponse;

  void main() throws Exception {
      HttpClient http = HttpClient.newHttpClient();
      HttpRequest metadataRequest = HttpRequest.newBuilder()
          .uri(URI.create("http://metadata.google.internal/computeMetadata/v1/instance/service-accounts/default/identity?audience=https://api.anthropic.com&format=full"))
          .header("Metadata-Flavor", "Google")
          .build();

      // The Java SDK takes the token itself or a file path, not a function; with
      // source("value"), path(...) holds the token. The SDK sends that same token
      // at every refresh of the Anthropic access token, which fails once it has
      // expired or, if it has a jti claim, been used. For a longer-running
      // process, pass source("file") and write a new token to the file before
      // each refresh.
      String googleIdentityToken = http.send(metadataRequest, HttpResponse.BodyHandlers.ofString()).body();

      AnthropicClient client = AnthropicOkHttpClient.builder()
          .configurationProvider(InMemoryProfileConfigProvider.of(ProfileConfig.builder()
              .organizationId(System.getenv("ANTHROPIC_ORGANIZATION_ID"))
              .workspaceId(System.getenv("ANTHROPIC_WORKSPACE_ID"))
              .authentication(AuthenticationConfig.builder()
                  .type(AuthenticationType.OIDC_FEDERATION)
                  .federationRuleId(System.getenv("ANTHROPIC_FEDERATION_RULE_ID"))
                  .serviceAccountId(System.getenv("ANTHROPIC_SERVICE_ACCOUNT_ID"))
                  .identityToken(IdentityTokenConfig.builder()
                      .source("value")
                      .path(googleIdentityToken)
                      .build())
                  .build())
              .build()))
          .build();

      var message = client.messages().create(MessageCreateParams.builder()
          .model(Model.CLAUDE_OPUS_5_6)
          .maxTokens(1024)
          .addUserMessage("Hello from Cloud Run")
          .build());

      IO.println(message.content());
  }
  ```

  ```php PHP
  use Anthropic\Client;
  use Anthropic\Lib\Credentials\CredentialResult;
  use Anthropic\Lib\Credentials\IdentityTokenProvider;
  use Anthropic\Lib\Credentials\TokenCache;
  use Anthropic\Lib\Credentials\WorkloadIdentityCredentials;
  use Anthropic\Messages\Model;

  const METADATA_URL = 'http://metadata.google.internal/computeMetadata/v1/instance/service-accounts/default/identity?audience=https://api.anthropic.com&format=full';

  class GoogleIdentityToken implements IdentityTokenProvider
  {
      public function getIdentityToken(): string
      {
          $context = stream_context_create([
              'http' => ['header' => "Metadata-Flavor: Google\r\n"],
          ]);

          return file_get_contents(METADATA_URL, false, $context);
      }
  }

  $credentials = new CredentialResult(
      provider: new TokenCache(new WorkloadIdentityCredentials(
          identityProvider: new GoogleIdentityToken(),
          federationRuleId: getenv('ANTHROPIC_FEDERATION_RULE_ID'),
          organizationId: getenv('ANTHROPIC_ORGANIZATION_ID'),
          serviceAccountId: getenv('ANTHROPIC_SERVICE_ACCOUNT_ID'),
          workspaceId: getenv('ANTHROPIC_WORKSPACE_ID') ?: null,
      )),
  );
  $client = new Client(credentials: $credentials);

  $message = $client->messages->create(
      model: Model::CLAUDE_OPUS_5_6,
      maxTokens: 1024,
      messages: [['role' => 'user', 'content' => 'Hello from Cloud Run']],
  );
  $textBlock = array_find($message->content, static fn ($block): bool => $block instanceof \Anthropic\Messages\TextBlock);
  echo $textBlock->text, PHP_EOL;
  ```

  ```ruby Ruby
  require "anthropic"
  require "net/http"

  METADATA_URL = "http://metadata.google.internal/computeMetadata/v1/instance/service-accounts/default/identity?audience=https://api.anthropic.com&format=full"

  credentials = Anthropic::Credentials::WorkloadIdentity.new(
    identity_token_provider: -> { Net::HTTP.get(URI(METADATA_URL), {"Metadata-Flavor" => "Google"}) },
    federation_rule_id: ENV.fetch("ANTHROPIC_FEDERATION_RULE_ID"),
    organization_id: ENV.fetch("ANTHROPIC_ORGANIZATION_ID"),
    service_account_id: ENV.fetch("ANTHROPIC_SERVICE_ACCOUNT_ID"),
    workspace_id: ENV["ANTHROPIC_WORKSPACE_ID"]
  )
  client = Anthropic::Client.new(credentials: credentials)

  message = client.messages.create(
    model: Anthropic::Model::CLAUDE_OPUS_5_6,
    max_tokens: 1024,
    messages: [{role: "user", content: "Hello from Cloud Run"}]
  )
  puts message.content.find { |block| block.is_a?(Anthropic::Models::TextBlock) }.text
  ```

  ```rust Rust
  // cargo add google-cloud-auth --features idtoken
  use std::env;

  use anthropic::{
      ClientBuilder,
      credentials::{IdentityToken, WorkloadIdentity},
      types::messages::{MessageCreateParams, MessageParam, Model},
  };
  use google_cloud_auth::credentials::idtoken;

  const AUDIENCE: &str = "https://api.anthropic.com";

  async fn fetch_google_identity_token() -> anyhow::Result<String> {
      let credentials = idtoken::Builder::new(AUDIENCE)
          .with_include_email()
          .build()?;
      Ok(credentials.id_token().await?)
  }

  #[tokio::main]
  async fn main() -> anyhow::Result<()> {
      let workload = WorkloadIdentity::builder()
          .identity_token(IdentityToken::from_fn(fetch_google_identity_token))
          .federation_rule_id(env::var("ANTHROPIC_FEDERATION_RULE_ID")?)
          .organization_id(env::var("ANTHROPIC_ORGANIZATION_ID")?)
          .service_account_id(env::var("ANTHROPIC_SERVICE_ACCOUNT_ID")?)
          .workspace_id(env::var("ANTHROPIC_WORKSPACE_ID").unwrap_or_default())
          .build();
      let client = ClientBuilder::from_env().credentials(workload).build()?;

      let question = MessageParam::user("Hello from Cloud Run");
      let params = MessageCreateParams::builder()
          .model(Model::ClaudeOpus5_6)
          .max_tokens(1024)
          .messages([question])
          .build();
      let message = client.messages().create(params).await?;
      println!("{}", message.text());
      Ok(())
  }
  ```
</CodeGroup>

Google identity tokens expire after roughly 1 hour. With a token provider, the SDK calls it again and repeats the exchange automatically before expiry. For shell scripts that run longer than the access token’s `expires_in`, refresh on a timer and repeat the exchange.

## Verify the setup

From inside your workload, decode the identity token and confirm the claims match your rule:

```bash cURL
curl -sS -H "Metadata-Flavor: Google" \
  "http://metadata.google.internal/computeMetadata/v1/instance/service-accounts/default/identity?audience=https://api.anthropic.com&format=full" \
  | jq -rR 'split(".")[1] | gsub("-";"+") | gsub("_";"/") | @base64d | fromjson'
```

Check that `iss` is `https://accounts.google.com`, `aud` is `https://api.anthropic.com`, and `email` matches the value in your federation rule. Then run the exchange from the previous section. A successful exchange returns an `access_token` starting with `sk-ant-oat01-` and an `expires_in` value in seconds. If the exchange fails with the opaque `401` `authentication_error` response (message `Authentication failed`), check the [authentication history page](https://platform.claude.com/keys/workload-identity?tab=history) in the Claude Console for the deny reason. Then see [Troubleshoot a failed exchange](https://platform.claude.com/docs/en/manage-claude/wif-reference#troubleshoot-a-failed-exchange). The most common Google Cloud-side cause is a missing `email` claim. Request the token with `format=full` so that it includes the claim.

## Scope your rule

<Warning>
  The Google `sub` claim is the service account’s opaque numeric unique ID and has no stable prefix. A `subject_prefix` with a trailing `*` matches arbitrary service accounts across every Google Cloud project, and any of them could obtain a federated Anthropic token.
</Warning>

Lock the rule’s `match` block to the narrowest scope that fits your use case:

* **Match `sub` exactly:** Set the full numeric unique ID in `claims.sub` and never use `subject_prefix` for Google tokens.
* **Pin the `email` claim:** Add `claims.email` alongside `sub` so both the stable ID and the readable address must match.
* **Pin the audience:** Set `audience` to the exact value you request from the metadata server so the rule rejects tokens issued for other consumers.
* **Pin the project on GKE:** For `format=full` tokens, add a `condition` such as `claims.google.compute_engine.project_id == "my-project"` to restrict the rule to one project’s nodes.

## Next steps

* Read the [Workload Identity Federation](https://platform.claude.com/docs/en/manage-claude/workload-identity-federation) page for the full resource model and SDK credential precedence.
* Add a separate federation rule for each environment (production, staging) so you can revoke one without affecting the others.