---
title: Use WIF with Idira Secure Workload Access
url: https://platform.claude.com/docs/en/manage-claude/wif-providers/idira-swa
description: Federate Idira Secure Workload Access (SPIFFE) workload identities to the Claude API with Workload Identity Federation.
---

Secure Workload Access (SWA) is the [SPIFFE](https://spiffe.io/) implementation in Secrets Manager from Idira (formerly CyberArk). SWA gives your workload a SPIFFE ID and issues it a JWT-SVID (SPIFFE Verifiable Identity Document). A JWT-SVID is a short-lived JSON Web Token (JWT) that carries the ID.

To call the Claude API, your workload exchanges the JWT-SVID for an Anthropic access token through [Workload Identity Federation](https://platform.claude.com/docs/en/manage-claude/workload-identity-federation) (WIF). This works anywhere the SWA Agent runs: Kubernetes pods, virtual machines (VMs), and bare-metal hosts.

## Before you begin

You need:

* An SWA trust domain with a node group that assigns your workload a SPIFFE ID. To set up SWA, see [Authenticate Secure Workload Access workloads with the Claude API](https://docs.cyberark.com/secrets-manager-saas/latest/en/content/conjurcloud/ccl-swa-claude.htm) in Idira’s documentation.
* The SWA Agent running on your workload’s host.
* The trust domain’s `jwt.token_ttl` set to `3600` seconds or less. By default, Anthropic rejects JWT-SVIDs that last longer.
* Permission to create service accounts, federation issuers, and federation rules in the Claude Console.

## Connect your workload

In this setup, [spiffe-helper](https://github.com/spiffe/spiffe-helper) keeps a current JWT-SVID in a file, and the SDK reads that file. To fetch the JWT-SVID in your code, [use a token provider](https://platform.claude.com/docs/en/manage-claude/wif-providers/idira-swa#use-a-token-provider-instead-of-a-file) instead.

If your SPIFFE IDs use a custom template or include a pod or container name, see [Special cases](https://platform.claude.com/docs/en/manage-claude/wif-providers/idira-swa#special-cases) first.

<Steps>
  <Step title="Find the issuer URL">
    To find your trust domain’s issuer URL, request the trust domain from the Secrets Manager API. Replace `acme` with your tenant subdomain and `prod.example.com` with your trust domain name. Set `TOKEN` to a Secrets Manager access token, as described in [Configure OIDC issuer values for Secure Workload Access](https://docs.cyberark.com/secrets-manager-saas/latest/en/content/conjurcloud/ccl-swa-oidc.htm).

    ```bash
    curl -sS "https://acme.secretsmgr.cyberark.cloud/api/swa/trust-domains/prod.example.com" \
      -H "Authorization: Token token=\"$TOKEN\"" \
      -H "Accept: application/x.secretsmgr.v2+json"
    ```

    In the response, find `jwt.discovery_endpoints.oidc_discovery_url`. To get the issuer URL, remove `/.well-known/openid-configuration` from the end.
  </Step>

  <Step title="Check that Anthropic can reach the issuer">
    To confirm that Anthropic can fetch your trust domain’s public keys, request the OpenID Connect (OIDC) discovery document. Send the request from outside your network, with no credentials. Use the `oidc_discovery_url` value from the previous step:

    ```bash
    curl -sS "https://acme.secretsmgr.cyberark.cloud/api/swa/trust-domains/prod.example.com/.well-known/openid-configuration"
    ```

    Check that `issuer` in the response matches your issuer URL exactly. Then, request the `jwks_uri` URL and check that `keys` isn’t empty. If either request fails, see [If Anthropic can’t reach your issuer](https://platform.claude.com/docs/en/manage-claude/wif-providers/idira-swa#if-anthropic-cant-reach-your-issuer).
  </Step>

  <Step title="Find the SPIFFE ID">
    To get the SPIFFE ID, fill in your node group’s template. The defaults are:

    * **Kubernetes:** `spiffe://<trust-domain>/<node-group>/ns/<namespace>/sa/<service-account>`
    * **Unix hosts:** `spiffe://<trust-domain>/<node-group>/workload/<identifier>`

    SWA identifies spiffe-helper itself, so fill in the values for where spiffe-helper runs. In Kubernetes, use your pod’s namespace and Kubernetes service account. After step 6, you can [check the claims](https://platform.claude.com/docs/en/manage-claude/wif-providers/idira-swa#check-the-claims) to confirm the ID.
  </Step>

  <Step title="Configure Claude Platform">
    In the Claude Console, go to the [Workload identity](https://platform.claude.com/keys/workload-identity) page (`platform.claude.com/keys/workload-identity`) and click **Connect workload** to open the wizard. Select **New provider**, then **Custom OIDC**. Your workload needs a federation issuer, a federation rule, and a service account.

    The wizard creates these resources for you. Use the following values whether you enter them in the wizard or send them to the [Admin API](https://platform.claude.com/docs/en/manage-claude/wif-admin-api):

    1. **Federation issuer:** Register the SWA issuer URL in `discovery` mode.

       ```json
       {
         "name": "swa-prod",
         "issuer_url": "https://acme.secretsmgr.cyberark.cloud/api/swa/trust-domains/prod.example.com",
         "jwks": { "type": "discovery" }
       }
       ```

    2. **Federation rule:** To give access to only your workload, set `subject_prefix` to the full SPIFFE ID and `audience` to `https://api.anthropic.com`.

       ```json
       {
         "name": "swa-prod-my-service-account",
         "issuer_id": "fdis_...",
         "match": {
           "subject_prefix": "spiffe://prod.example.com/k8s-nodegroup/ns/my-namespace/sa/my-service-account",
           "audience": "https://api.anthropic.com"
         },
         "target": {
           "type": "service_account",
           "service_account_id": "svac_..."
         },
         "workspace_id": "wrkspc_...",
         "oauth_scope": "workspace:developer",
         "token_lifetime_seconds": 600
       }
       ```

    3. **Service account:** Choose the service account that your workload acts as.

    The wizard creates the rule and shows a test snippet. Copy its IDs for step 6.
  </Step>

  <Step title="Run spiffe-helper">
    <Warning>
      Any process that can read the token file can call the Claude API as your workload. Make the file readable only by your workload.
    </Warning>

    spiffe-helper fetches a JWT-SVID from the SWA Agent, writes it to a file, and replaces it before it expires.

    <Tabs>
      <Tab title="Kubernetes">
        Create `helper.conf` with the SWA Agent socket and the Anthropic audience:

        ```text helper.conf
        agent_address = "/tmp/swa-agent/public/api.sock"
        # The JWT-SVID file is written under cert_dir
        cert_dir      = "/run/swa-agent/anthropic"
        daemon_mode   = true

        jwt_svids = [{
            jwt_audience       = "https://api.anthropic.com"
            jwt_svid_file_name = "token"
        }]
        ```

        Then, add spiffe-helper to your pod:

        1. Add a sidecar container that runs `spiffe-helper -config helper.conf` as the same user as your workload. Mount `helper.conf` in its working directory, for example from a ConfigMap.
        2. To keep the token off disk, mount a memory-backed `emptyDir` volume (`medium: Memory`) at `/run/swa-agent/anthropic` in both the sidecar and your application container.
        3. Use a `hostPath` volume to mount `/tmp/swa-agent/public` at the same path in the sidecar. Mount this directory instead of the socket file, so the mount keeps working when the SWA Agent restarts.
      </Tab>

      <Tab title="VMs and bare metal">
        Create `helper.conf` with the SWA Agent socket and the Anthropic audience. To keep the token off disk, use a tmpfs directory for `cert_dir`:

        ```text helper.conf
        agent_address = "/run/swa-agent/api.sock"
        # The JWT-SVID file is written under cert_dir
        cert_dir      = "/run/swa-agent/anthropic"
        daemon_mode   = true

        jwt_svids = [{
            jwt_audience       = "https://api.anthropic.com"
            jwt_svid_file_name = "token"
        }]
        ```

        Then, add a system service that runs `spiffe-helper -config helper.conf` as the same user as your workload. Have the service create `cert_dir` when it starts, because a reboot clears tmpfs. In systemd, set `RuntimeDirectory=swa-agent/anthropic` and `RuntimeDirectoryMode=0700`.
      </Tab>
    </Tabs>

    Check that your workload can read the `token` file in `cert_dir`.
  </Step>

  <Step title="Set the environment variables">
    To point the SDK at your rule and token file, set these [environment variables](https://platform.claude.com/docs/en/manage-claude/wif-reference#environment-variables) on your workload:

    | Variable | Value |
    | ----- | ----- |
    | `ANTHROPIC_FEDERATION_RULE_ID` | Your federation rule’s ID |
    | `ANTHROPIC_ORGANIZATION_ID` | Your organization’s ID |
    | `ANTHROPIC_SERVICE_ACCOUNT_ID` | Your Anthropic service account’s ID |
    | `ANTHROPIC_WORKSPACE_ID` | Your workspace’s ID |
    | `ANTHROPIC_IDENTITY_TOKEN_FILE` | `/run/swa-agent/anthropic/token` |
  </Step>

  <Step title="Call the Claude API">
    Run this sample where your workload runs. The SDK rereads the token file each time it needs a new access token.

    <CodeGroup>
      ```bash cURL
      JWT=$(cat "$ANTHROPIC_IDENTITY_TOKEN_FILE")

      ACCESS_TOKEN=$(curl -sS https://api.anthropic.com/v1/oauth/token \
        -H "content-type: application/json" \
        -d @- <<JSON | jq -r .access_token
      {
        "grant_type": "urn:ietf:params:oauth:grant-type:jwt-bearer",
        "assertion": "$JWT",
        "federation_rule_id": "$ANTHROPIC_FEDERATION_RULE_ID",
        "organization_id": "$ANTHROPIC_ORGANIZATION_ID",
        "service_account_id": "$ANTHROPIC_SERVICE_ACCOUNT_ID",
        "workspace_id": "$ANTHROPIC_WORKSPACE_ID"
      }
      JSON
      )

      curl https://api.anthropic.com/v1/messages \
        -H "authorization: Bearer $ACCESS_TOKEN" \
        -H "anthropic-version: 2026-10-21" \
        -H "content-type: application/json" \
        -d '{
          "model": "claude-opus-5-6",
          "max_tokens": 1024,
          "messages": [{"role": "user", "content": "Hello, Claude"}]
        }'
      ```

      ```bash CLI
      # Reads the JWT-SVID that spiffe-helper writes to
      # ANTHROPIC_IDENTITY_TOKEN_FILE, plus ANTHROPIC_FEDERATION_RULE_ID,
      # ANTHROPIC_ORGANIZATION_ID, and ANTHROPIC_SERVICE_ACCOUNT_ID.
      # For a rule enabled for all workspaces or more than one, set ANTHROPIC_PROFILE
      # to a federation profile that sets workspace_id.
      ant messages create \
        --model claude-opus-5-6 \
        --max-tokens 1024 \
        --message '{role: user, content: "Hello, Claude"}'
      ```

      ```python Python
      # Reads the JWT-SVID that spiffe-helper writes to
      # ANTHROPIC_IDENTITY_TOKEN_FILE, plus ANTHROPIC_FEDERATION_RULE_ID,
      # ANTHROPIC_ORGANIZATION_ID, ANTHROPIC_SERVICE_ACCOUNT_ID, and ANTHROPIC_WORKSPACE_ID.
      client = anthropic.Anthropic()

      message = client.messages.create(
          model="claude-opus-5-6",
          max_tokens=1024,
          messages=[{"role": "user", "content": "Hello, Claude"}],
      )
      print(next(block.text for block in message.content if block.type == "text"))
      ```

      ```typescript TypeScript
      // Reads the JWT-SVID that spiffe-helper writes to
      // ANTHROPIC_IDENTITY_TOKEN_FILE, plus ANTHROPIC_FEDERATION_RULE_ID,
      // ANTHROPIC_ORGANIZATION_ID, ANTHROPIC_SERVICE_ACCOUNT_ID, and ANTHROPIC_WORKSPACE_ID.
      const client = new Anthropic();

      const message = await client.messages.create({
        model: "claude-opus-5-6",
        max_tokens: 1024,
        messages: [{ role: "user", content: "Hello, Claude" }]
      });
      for (const block of message.content) {
        if (block.type === "text") {
          console.log(block.text);
        }
      }
      ```

      ```csharp C#
      // Reads the JWT-SVID that spiffe-helper writes to
      // ANTHROPIC_IDENTITY_TOKEN_FILE, plus ANTHROPIC_FEDERATION_RULE_ID,
      // ANTHROPIC_ORGANIZATION_ID, ANTHROPIC_SERVICE_ACCOUNT_ID, and ANTHROPIC_WORKSPACE_ID.
      AnthropicClient client = new();

      var message = await client.Messages.Create(new()
      {
          Model = Model.ClaudeOpus5_6,
          MaxTokens = 1024,
          Messages = [new UserMessageParam { Content = "Hello, Claude" }],
      });
      foreach (var block in message.Content)
      {
          if (block.Value is TextBlock textBlock)
          {
              Console.WriteLine(textBlock.Text);
          }
      }
      ```

      ```go Go
      // Reads the JWT-SVID that spiffe-helper writes to
      // ANTHROPIC_IDENTITY_TOKEN_FILE, plus ANTHROPIC_FEDERATION_RULE_ID,
      // ANTHROPIC_ORGANIZATION_ID, ANTHROPIC_SERVICE_ACCOUNT_ID, and ANTHROPIC_WORKSPACE_ID.
      client := anthropic.NewClient()

      message, err := client.Messages.New(context.TODO(), anthropic.MessageNewParams{
      	Model:     anthropic.ModelClaudeOpus5_6,
      	MaxTokens: 1024,
      	Messages: []anthropic.MessageParam{
      		anthropic.NewUserMessage(anthropic.NewTextBlock("Hello, Claude")),
      	},
      })
      if err != nil {
      	panic(err)
      }
      for _, block := range message.Content {
      	if textBlock, ok := block.AsAny().(anthropic.TextBlock); ok {
      		fmt.Println(textBlock.Text)
      		break
      	}
      }
      ```

      ```java Java
      // Reads the JWT-SVID that spiffe-helper writes to
      // ANTHROPIC_IDENTITY_TOKEN_FILE, plus ANTHROPIC_FEDERATION_RULE_ID,
      // ANTHROPIC_ORGANIZATION_ID, ANTHROPIC_SERVICE_ACCOUNT_ID, and ANTHROPIC_WORKSPACE_ID.
      AnthropicClient client = AnthropicOkHttpClient.fromEnv();

      var message = client.messages().create(MessageCreateParams.builder()
          .model(Model.CLAUDE_OPUS_5_6)
          .maxTokens(1024)
          .addUserMessage("Hello, Claude")
          .build());

      message.content().stream()
          .flatMap(block -> block.text().stream())
          .forEach(textBlock -> IO.println(textBlock.text()));
      ```

      ```php PHP
      // Reads the JWT-SVID that spiffe-helper writes to
      // ANTHROPIC_IDENTITY_TOKEN_FILE, plus ANTHROPIC_FEDERATION_RULE_ID,
      // ANTHROPIC_ORGANIZATION_ID, ANTHROPIC_SERVICE_ACCOUNT_ID, and ANTHROPIC_WORKSPACE_ID.
      $client = new Client();

      $message = $client->messages->create(
          model: Model::CLAUDE_OPUS_5_6,
          maxTokens: 1024,
          messages: [['role' => 'user', 'content' => 'Hello, Claude']],
      );
      foreach ($message->content as $block) {
          if ($block instanceof \Anthropic\Messages\TextBlock) {
              echo $block->text, PHP_EOL;
          }
      }
      ```

      ```ruby Ruby
      # Reads the JWT-SVID that spiffe-helper writes to
      # ANTHROPIC_IDENTITY_TOKEN_FILE, plus ANTHROPIC_FEDERATION_RULE_ID,
      # ANTHROPIC_ORGANIZATION_ID, ANTHROPIC_SERVICE_ACCOUNT_ID, and ANTHROPIC_WORKSPACE_ID.
      client = Anthropic::Client.new

      message = client.messages.create(
        model: Anthropic::Model::CLAUDE_OPUS_5_6,
        max_tokens: 1024,
        messages: [{ role: "user", content: "Hello, Claude" }]
      )
      message.content.each do |block|
        puts block.text if block.is_a?(Anthropic::Models::TextBlock)
      end
      ```

      ```rust Rust
      // Reads the JWT-SVID that spiffe-helper writes to
      // ANTHROPIC_IDENTITY_TOKEN_FILE, plus ANTHROPIC_FEDERATION_RULE_ID,
      // ANTHROPIC_ORGANIZATION_ID, ANTHROPIC_SERVICE_ACCOUNT_ID, and ANTHROPIC_WORKSPACE_ID.
      let client = Client::from_env()?;

      let question = MessageParam::user("Hello, Claude");
      let params = MessageCreateParams::builder()
          .model(Model::ClaudeOpus5_6)
          .max_tokens(1024)
          .messages([question])
          .build();
      let message = client.messages().create(&params).await?;
      println!("{}", message.text());
      ```
    </CodeGroup>
  </Step>

  <Step title="Check the result">
    Your setup works if Claude replies and the [**Authentication events**](https://platform.claude.com/keys/workload-identity?tab=history) tab in the Claude Console shows a successful exchange. If not, see [SWA troubleshooting](https://platform.claude.com/docs/en/manage-claude/wif-providers/idira-swa#troubleshooting).
  </Step>
</Steps>

## Use a token provider instead of a file

To keep the JWT-SVID in memory, pass the SDK a token provider, a function that fetches it from the SWA Agent. This needs a third-party [SPIFFE library](https://spiffe.io/docs/latest/deploying/libraries/) and isn’t available in every language.

These steps replace steps 5–8 of [Connect your workload](https://platform.claude.com/docs/en/manage-claude/wif-providers/idira-swa#connect-your-workload). Your rule must match your workload’s SPIFFE ID, which can differ from spiffe-helper’s.

<Steps>
  <Step title="Connect to the SWA Agent socket">
    <Warning>
      Any process that can fetch your workload’s JWT-SVID can call the Claude API as your workload. Limit which processes can reach the socket.
    </Warning>

    In Kubernetes, use a `hostPath` volume to mount `/tmp/swa-agent/public` at the same path in your application container. Then, point the client library at the socket:

    ```bash
    export SPIFFE_ENDPOINT_SOCKET="unix:///tmp/swa-agent/public/api.sock"
    ```

    On VMs and bare metal, use `unix:///run/swa-agent/api.sock` instead.
  </Step>

  <Step title="Point the SDK at your rule">
    Set `ANTHROPIC_FEDERATION_RULE_ID`, `ANTHROPIC_ORGANIZATION_ID`, `ANTHROPIC_SERVICE_ACCOUNT_ID`, and `ANTHROPIC_WORKSPACE_ID` on your workload.
  </Step>

  <Step title="Call the Claude API with the provider">
    Run this sample where your workload runs. The SDK calls the provider each time it needs a new access token.

    <CodeGroup exclude="shell, java, php, ruby">
      <CodeGroupItem language="cURL">
        A token provider is an SDK feature, so a curl request can’t use one. Use a token file, as in [Connect your workload](https://platform.claude.com/docs/en/manage-claude/wif-providers/idira-swa#connect-your-workload).
      </CodeGroupItem>

      <CodeGroupItem language="CLI">
        The `ant` CLI has no token provider. Use a token file, as in [Connect your workload](https://platform.claude.com/docs/en/manage-claude/wif-providers/idira-swa#connect-your-workload).
      </CodeGroupItem>

      ```python Python
      import os
      from anthropic import WorkloadIdentityCredentials
      from spiffe import JwtSource  # pip install spiffe

      AUDIENCE = "https://api.anthropic.com"

      # Connects to the SWA Agent socket at SPIFFE_ENDPOINT_SOCKET.
      jwt_source = JwtSource()


      def fetch_jwt_svid() -> str:
          svid = jwt_source.fetch_svid(audience={AUDIENCE})  # audience is a set of strings
          return svid.token


      client = anthropic.Anthropic(
          credentials=WorkloadIdentityCredentials(
              identity_token_provider=fetch_jwt_svid,
              federation_rule_id=os.environ["ANTHROPIC_FEDERATION_RULE_ID"],
              organization_id=os.environ["ANTHROPIC_ORGANIZATION_ID"],
              service_account_id=os.environ["ANTHROPIC_SERVICE_ACCOUNT_ID"],
              workspace_id=os.environ.get("ANTHROPIC_WORKSPACE_ID"),
          ),
      )

      message = client.messages.create(
          model="claude-opus-5-6",
          max_tokens=1024,
          messages=[{"role": "user", "content": "Hello, Claude"}],
      )
      print(next(block.text for block in message.content if block.type == "text"))
      ```

      ```typescript TypeScript
      import { oidcFederationProvider } from "@anthropic-ai/sdk/lib/credentials/oidc-federation";
      import { SpiffeClient } from "@jeengbe/spiffe"; // npm install @jeengbe/spiffe

      const AUDIENCE = "https://api.anthropic.com";

      // Connects to the SWA Agent socket at SPIFFE_ENDPOINT_SOCKET.
      const spiffe = new SpiffeClient();

      const client = new Anthropic({
        credentials: oidcFederationProvider({
          identityTokenProvider: () => spiffe.getJwt(AUDIENCE),
          federationRuleId: process.env.ANTHROPIC_FEDERATION_RULE_ID!,
          organizationId: process.env.ANTHROPIC_ORGANIZATION_ID!,
          serviceAccountId: process.env.ANTHROPIC_SERVICE_ACCOUNT_ID,
          workspaceId: process.env.ANTHROPIC_WORKSPACE_ID,
          baseURL: "https://api.anthropic.com",
          fetch
        })
      });

      const message = await client.messages.create({
        model: "claude-opus-5-6",
        max_tokens: 1024,
        messages: [{ role: "user", content: "Hello, Claude" }]
      });
      for (const block of message.content) {
        if (block.type === "text") {
          console.log(block.text);
        }
      }
      ```

      ```csharp C#
      using Anthropic.Core;
      using Anthropic.Credentials;
      using Anthropic.Models.Messages;
      using Spiffe.Grpc; // dotnet add package Spiffe
      using Spiffe.Svid.Jwt;
      using Spiffe.WorkloadApi;

      // Connects to the SWA Agent socket at SPIFFE_ENDPOINT_SOCKET.
      using var channel = GrpcChannelFactory.CreateChannel(
          Environment.GetEnvironmentVariable("SPIFFE_ENDPOINT_SOCKET")!);

      var credentials = new WorkloadIdentityCredentials(new WorkloadIdentityOptions
      {
          IdentityTokenProvider = new JwtSvidProvider(WorkloadApiClient.Create(channel)),
          FederationRuleId = Environment.GetEnvironmentVariable("ANTHROPIC_FEDERATION_RULE_ID")!,
          OrganizationId = Environment.GetEnvironmentVariable("ANTHROPIC_ORGANIZATION_ID"),
          ServiceAccountId = Environment.GetEnvironmentVariable("ANTHROPIC_SERVICE_ACCOUNT_ID"),
          WorkspaceId = Environment.GetEnvironmentVariable("ANTHROPIC_WORKSPACE_ID"),
      });
      AnthropicClient client = new(new ClientOptions { Credentials = credentials });

      var message = await client.Messages.Create(new()
      {
          Model = Model.ClaudeOpus5_6,
          MaxTokens = 1024,
          Messages = [new UserMessageParam { Content = "Hello, Claude" }],
      });
      foreach (var block in message.Content)
      {
          if (block.Value is TextBlock textBlock)
          {
              Console.WriteLine(textBlock.Text);
          }
      }

      class JwtSvidProvider(IWorkloadApiClient workloadApi) : IIdentityTokenProvider
      {
          public async Task<string> GetIdentityTokenAsync(CancellationToken cancellationToken = default)
          {
              var request = new JwtSvidParams(
                  audience: "https://api.anthropic.com", extraAudiences: [], subject: null);
              var svids = await workloadApi.FetchJwtSvidsAsync(request, cancellationToken);
              return svids[0].Token;
          }
      }
      ```

      ```go Go
      import (
      	"context"
      	"fmt"
      	"os"

      	"github.com/anthropics/anthropic-sdk-go/v2"
      	"github.com/anthropics/anthropic-sdk-go/v2/option"
      	"github.com/spiffe/go-spiffe/v2/svid/jwtsvid"
      	"github.com/spiffe/go-spiffe/v2/workloadapi"
      )

      func main() {
      	const audience = "https://api.anthropic.com"

      	ctx := context.Background()
      	source, err := workloadapi.NewJWTSource(ctx)
      	if err != nil {
      		panic(err)
      	}
      	defer source.Close()

      	fetchJWTSVID := func(ctx context.Context) (string, error) {
      		svid, err := source.FetchJWTSVID(ctx, jwtsvid.Params{Audience: audience})
      		if err != nil {
      			return "", err
      		}
      		return svid.Marshal(), nil
      	}

      	client := anthropic.NewClient(
      		option.WithFederationTokenProvider(fetchJWTSVID, option.FederationOptions{
      			FederationRuleID: os.Getenv("ANTHROPIC_FEDERATION_RULE_ID"),
      			OrganizationID:   os.Getenv("ANTHROPIC_ORGANIZATION_ID"),
      			ServiceAccountID: os.Getenv("ANTHROPIC_SERVICE_ACCOUNT_ID"),
      			WorkspaceID:      os.Getenv("ANTHROPIC_WORKSPACE_ID"),
      		}),
      	)

      	message, err := client.Messages.New(ctx, anthropic.MessageNewParams{
      		Model:     anthropic.ModelClaudeOpus5_6,
      		MaxTokens: 1024,
      		Messages: []anthropic.MessageParam{
      			anthropic.NewUserMessage(anthropic.NewTextBlock("Hello, Claude")),
      		},
      	})
      	if err != nil {
      		panic(err)
      	}
      	for _, block := range message.Content {
      		if textBlock, ok := block.AsAny().(anthropic.TextBlock); ok {
      			fmt.Println(textBlock.Text)
      			break
      		}
      	}
      }
      ```

      <CodeGroupItem language="Java">
        The Java SDK has no token provider. Use a token file, as in [Connect your workload](https://platform.claude.com/docs/en/manage-claude/wif-providers/idira-swa#connect-your-workload).
      </CodeGroupItem>

      <CodeGroupItem language="PHP">
        The token provider needs a SPIFFE Workload API client library in PHP. If you don’t have one, use a token file, as in [Connect your workload](https://platform.claude.com/docs/en/manage-claude/wif-providers/idira-swa#connect-your-workload).
      </CodeGroupItem>

      <CodeGroupItem language="Ruby">
        The token provider needs a SPIFFE Workload API client library in Ruby. If you don’t have one, use a token file, as in [Connect your workload](https://platform.claude.com/docs/en/manage-claude/wif-providers/idira-swa#connect-your-workload).
      </CodeGroupItem>

      ```rust Rust
      // cargo add anyhow spiffe --features spiffe/jwt-source
      use std::env;

      use anthropic::{
          ClientBuilder,
          credentials::{IdentityToken, WorkloadIdentity},
          types::messages::{MessageCreateParams, MessageParam, Model},
      };
      use spiffe::JwtSource;

      const AUDIENCE: &str = "https://api.anthropic.com";

      #[tokio::main]
      async fn main() -> anyhow::Result<()> {
          // Connects to the SWA Agent socket at SPIFFE_ENDPOINT_SOCKET.
          let source = JwtSource::new().await?;
          let identity_token = IdentityToken::from_fn(async move || {
              let svid = source.fetch_jwt_svid([AUDIENCE]).await?;
              anyhow::Ok(svid.token().to_owned())
          });

          let workload = WorkloadIdentity::builder()
              .identity_token(identity_token)
              .federation_rule_id(env::var("ANTHROPIC_FEDERATION_RULE_ID")?)
              .organization_id(env::var("ANTHROPIC_ORGANIZATION_ID")?)
              .service_account_id(env::var("ANTHROPIC_SERVICE_ACCOUNT_ID")?)
              .workspace_id(env::var("ANTHROPIC_WORKSPACE_ID").unwrap_or_default())
              .build();
          let client = ClientBuilder::from_env().credentials(workload).build()?;

          let question = MessageParam::user("Hello, Claude");
          let params = MessageCreateParams::builder()
              .model(Model::ClaudeOpus5_6)
              .max_tokens(1024)
              .messages([question])
              .build();
          let message = client.messages().create(&params).await?;
          println!("{}", message.text());
          Ok(())
      }
      ```
    </CodeGroup>

    Your setup works if Claude replies. If not, see [SWA troubleshooting](https://platform.claude.com/docs/en/manage-claude/wif-providers/idira-swa#troubleshooting).
  </Step>
</Steps>

## Scope your rule

To limit which workloads get access, keep each rule as narrow as you can:

* **Match the full SPIFFE ID:** Use `*` in `subject_prefix` only if [part of the ID changes](https://platform.claude.com/docs/en/manage-claude/wif-providers/idira-swa#if-your-spiffe-id-includes-a-pod-or-container-name).
* **Request only the Anthropic audience:** If a JWT-SVID also lists another service’s audience, that service could present it to Anthropic. If you leave `audience` out of a rule, the rule still checks for `https://api.anthropic.com`.
* **Use one rule for each Anthropic service account:** To add a workload with different access, create a new rule and service account.
* **Limit how long access tokens last:** Set `token_lifetime_seconds` on the rule. For what else limits the lifetime and how the SDK refreshes the token, see [Token lifetime and refresh](https://platform.claude.com/docs/en/manage-claude/workload-identity-federation#token-lifetime-and-refresh).

## Troubleshooting

The [**Authentication events**](https://platform.claude.com/keys/workload-identity?tab=history) tab in the Claude Console shows your workload’s token exchanges.

### The exchange fails

If you get a `401` `authentication_error`, find the reason on the **Authentication events** tab, then apply its fix:

| Reason | Fix |
| ----- | ----- |
| `jwt_issuer_mismatch` | If `iss` is your SWA trust domain’s issuer URL, set your federation issuer’s `issuer_url` to that exact value, including any trailing slash. |
| `jwt_kid_not_in_jwks` | Check that your rule’s issuer has the SWA issuer URL, not your Kubernetes cluster’s. If the URL is right, see [Key rotation and caching](https://platform.claude.com/docs/en/manage-claude/wif-reference#key-rotation-and-caching). |
| `match_subject_prefix` | If `sub` is the SPIFFE ID of your workload or its spiffe-helper, update `subject_prefix` to match it. |
| `jwt_lifetime_too_long` | Lower the trust domain’s `jwt.token_ttl`, or raise the issuer’s maximum lifetime in the Claude Console. |

To see your JWT-SVID’s `iss` and `sub`, [check the claims](https://platform.claude.com/docs/en/manage-claude/wif-providers/idira-swa#check-the-claims).

For other reasons, see [Troubleshoot a failed exchange](https://platform.claude.com/docs/en/manage-claude/wif-reference#troubleshoot-a-failed-exchange). For errors before the exchange, such as a missing token file, see [Common SDK-side failures](https://platform.claude.com/docs/en/manage-claude/wif-reference#common-sdk-side-failures).

### Claude replies but no exchange appears

The SDK used another credential. Unset `ANTHROPIC_API_KEY` and `ANTHROPIC_AUTH_TOKEN`, then try again. For the full order, see [Credential precedence](https://platform.claude.com/docs/en/manage-claude/wif-reference#credential-precedence).

### Check the claims

To see what SWA issues your workload, decode a JWT-SVID where the workload runs. In Kubernetes, use `kubectl exec` in your application container. On VMs and bare metal, run the command as your workload’s user.

<Warning>
  Don’t paste a JWT-SVID into a web-based decoder. It’s a live credential.
</Warning>

If you use spiffe-helper, decode the token file with `jq`:

```bash
jq -rR 'split(".")[1] | gsub("-";"+") | gsub("_";"/") | @base64d | fromjson
  | {iss, sub, aud, lifetime: (.exp - .iat)}' "$ANTHROPIC_IDENTITY_TOKEN_FILE"
```

If you use a token provider, set `SPIFFE_ENDPOINT_SOCKET`, then fetch and decode a JWT-SVID. If you run this from a debug container or host shell that your node group’s policy doesn’t match, SWA doesn’t issue one. This example uses [py-spiffe](https://github.com/HewlettPackard/py-spiffe):

```bash
python3 - <<'PY'
import base64, json
from spiffe import JwtSource

with JwtSource() as source:
    svid = source.fetch_svid(audience={"https://api.anthropic.com"})
payload = svid.token.split(".")[1]
claims = json.loads(base64.urlsafe_b64decode(payload + "=" * (-len(payload) % 4)))
print("iss:", claims["iss"])
print("sub:", claims["sub"])
print("aud:", claims["aud"])
print("lifetime (seconds):", claims["exp"] - claims["iat"])
PY
```

If you can’t run Python there, make a test call and read the claims on the [**Authentication events**](https://platform.claude.com/keys/workload-identity?tab=history) tab instead.

Compare the output with these values:

| Field | Expected value |
| ----- | ----- |
| `iss` | The issuer URL you registered |
| `sub` | The SPIFFE ID your rule matches |
| `aud` | Contains `https://api.anthropic.com` |
| `lifetime` | `3600` or less, unless you raised the issuer’s maximum |

If `aud` doesn’t match, request the JWT-SVID with the Anthropic audience. For the other fields, use the fixes in [The exchange fails](https://platform.claude.com/docs/en/manage-claude/wif-providers/idira-swa#the-exchange-fails).

## Special cases

These cases change the issuer or rule that you create.

### If you use a custom SPIFFE ID template

Create the rule with the ID you expect from your template, then [check the claims](https://platform.claude.com/docs/en/manage-claude/wif-providers/idira-swa#check-the-claims) to confirm it.

### If your SPIFFE ID includes a pod or container name

<Warning>
  If `subject_prefix` ends in `*`, every workload whose SPIFFE ID starts with that prefix gets access.
</Warning>

If the ID ends with a pod or container name, replace that part of `subject_prefix` with `*`, as in `spiffe://prod.example.com/k8s-nodegroup/ns/my-namespace/sa/my-service-account/*`. Keep the `/` before the `*`, or the rule also matches `my-service-account-2`.

If the name is earlier in the ID, put the `*` there and add a `condition` that checks the rest of the ID. For how conditions work, see [Rule matching semantics](https://platform.claude.com/docs/en/manage-claude/wif-reference#rule-matching-semantics).

### If Anthropic can’t reach your issuer

`discovery` mode needs a public issuer. For other ways to give Anthropic your public keys, see [JWKS source modes](https://platform.claude.com/docs/en/manage-claude/wif-reference#jwks-source-modes).

### If you have more than one trust domain

Register one federation issuer for each trust domain. Each trust domain has its own issuer URL and signing keys.

## Next steps

<CardGroup cols={2}>
  <Card title="Use WIF with SPIFFE" icon="fingerprint" href="https://platform.claude.com/docs/en/manage-claude/wif-providers/spiffe">
    Set up WIF with SPIRE or another SPIFFE implementation.
  </Card>

  <Card title="Use WIF with Kubernetes" icon="cube" href="https://platform.claude.com/docs/en/manage-claude/wif-providers/kubernetes">
    Use Kubernetes service account tokens for workloads outside SWA.
  </Card>
</CardGroup>