---
title: Use WIF with Kubernetes
url: https://platform.claude.com/docs/en/manage-claude/wif-providers/kubernetes
description: Authenticate to the Claude API from self-managed Kubernetes clusters using projected service account tokens.
---

Self-managed Kubernetes clusters (kubeadm, k3s, OpenShift, and on-premise distributions) sign OIDC JSON Web Tokens (JWTs) for every pod through [projected service account tokens](https://kubernetes.io/docs/tasks/configure-pod-container/configure-service-account/#serviceaccount-token-volume-projection). The cluster’s API server acts as the OIDC issuer, and each token’s `sub` claim follows the form `system:serviceaccount:<namespace>:<service-account>`. You can find your cluster’s issuer URL by reading its discovery document:

```bash
kubectl get --raw /.well-known/openid-configuration | jq -r .issuer
```

<Note>
  The mechanism on this page is native to Kubernetes itself: the pod gets a projected service account token, and the cluster API server acts as the OIDC issuer. Every Kubernetes distribution uses it. If you run on a managed Kubernetes service, the cloud provider guides walk through where to find the provider-managed issuer URL: [AWS (EKS)](https://platform.claude.com/docs/en/manage-claude/wif-providers/aws#use-eks-projected-service-account-tokens), [Google Cloud (GKE)](https://platform.claude.com/docs/en/manage-claude/wif-providers/gcp), or [Azure (AKS)](https://platform.claude.com/docs/en/manage-claude/wif-providers/azure#use-entra-workload-identity-on-aks). If your cluster runs SPIRE, the SPIRE OIDC Discovery Provider is the issuer rather than the cluster API server. See [Use WIF with SPIFFE](https://platform.claude.com/docs/en/manage-claude/wif-providers/spiffe). For any other distribution or a managed provider not listed there, follow this guide and use the issuer URL your cluster reports.
</Note>

## Prerequisites

* Familiarity with [Workload Identity Federation (WIF) concepts](https://platform.claude.com/docs/en/manage-claude/workload-identity-federation#concepts): service accounts, federation issuers, and federation rules.

* A Kubernetes cluster with the [`--service-account-issuer`](https://kubernetes.io/docs/reference/command-line-tools-reference/kube-apiserver/) flag configured on the API server. Most distributions set this by default, and kubeadm clusters typically use `https://kubernetes.default.svc.cluster.local`. Your platform team can confirm the value if you don’t have direct access to the API server configuration.

* One of the following so Anthropic can validate token signatures:

  * The issuer’s JWKS endpoint is reachable from the public internet over HTTPS on port 443, or
  * You can fetch the JWKS from inside the cluster and register it in `inline` mode (covered in [Configure Anthropic](https://platform.claude.com/docs/en/manage-claude/wif-providers/kubernetes#configure-anthropic)).

* Permission to create service accounts, federation issuers, and federation rules in the Claude Console for your Anthropic organization.

## Configure Kubernetes

Project a service account token into your pod with the audience and lifetime that your federation rule expects. The `serviceAccountToken` projection writes a fresh JWT to the mount path and rotates it before `expirationSeconds` elapses.

```yaml Pod
apiVersion: v1
kind: Pod
metadata:
  name: inference-worker
  namespace: inference
spec:
  serviceAccountName: inference-worker
  volumes:
    - name: anthropic-token
      projected:
        sources:
          - serviceAccountToken:
              audience: https://api.anthropic.com
              expirationSeconds: 600
              path: token
  containers:
    - name: app
      image: your-registry/inference-worker:latest
      env:
        - name: ANTHROPIC_IDENTITY_TOKEN_FILE
          value: /var/run/secrets/anthropic.com/token
        - name: ANTHROPIC_FEDERATION_RULE_ID
          value: fdrl_...
        - name: ANTHROPIC_ORGANIZATION_ID
          value: 00000000-0000-0000-0000-000000000000
        - name: ANTHROPIC_SERVICE_ACCOUNT_ID
          value: svac_...
        - name: ANTHROPIC_WORKSPACE_ID  # required when the rule covers multiple workspaces
          value: wrkspc_...
      volumeMounts:
        - name: anthropic-token
          mountPath: /var/run/secrets/anthropic.com
          readOnly: true
```

The token issued for this pod carries `sub: "system:serviceaccount:inference:inference-worker"` and `aud: ["https://api.anthropic.com"]`.

## Configure Anthropic

In the Claude Console, go to the [Workload identity](https://platform.claude.com/keys/workload-identity) page (`platform.claude.com/keys/workload-identity`), click **Connect workload**, and select the **Kubernetes** tile. The wizard walks you through registering the issuer, creating a service account, and creating a federation rule.

The wizard creates these resources for you. Use the following values whether you enter them in the wizard or send them to the [Admin API](https://platform.claude.com/docs/en/manage-claude/wif-admin-api):

**Federation issuer:** Many self-managed clusters use an issuer URL such as `https://kubernetes.default.svc.cluster.local` that is not reachable from the public internet. If that applies to your cluster, choose the **inline** JWKS source and paste the cluster’s keys. Fetch them from inside the cluster:

```bash
kubectl get --raw /openid/v1/jwks
```

Then configure the issuer with the contents of the returned `keys` array (not the surrounding `{"keys": [...]}` wrapper):

```json
{
  "name": "onprem-k8s",
  "issuer_url": "https://kubernetes.default.svc.cluster.local",
  "jwks": {
    "type": "inline",
    "keys": [{ "kty": "RSA", "kid": "...", "n": "...", "e": "AQAB" }]
  }
}
```

In `inline` mode, Anthropic only compares the `issuer_url` against the JWT’s `iss` claim and never attempts to reach it. If your issuer is publicly reachable, use `"jwks": {"type": "discovery"}` instead.

<Warning>
  With `inline` keys you are responsible for updating the issuer when the cluster rotates its service account signing key. Rotation is rare (typically only during cluster upgrades), but token exchanges fail with a signature error until you push the new JWKS.
</Warning>

**Federation rule:** Match the service account’s `sub` claim and the audience you set on the projected token.

```json
{
  "name": "onprem-inference",
  "issuer_id": "fdis_...",
  "match": {
    "subject_prefix": "system:serviceaccount:inference:inference-worker",
    "audience": "https://api.anthropic.com"
  },
  "target": {
    "type": "service_account",
    "service_account_id": "svac_..."
  },
  "workspace_id": "wrkspc_...",
  "oauth_scope": "workspace:developer",
  "token_lifetime_seconds": 3600
}
```

Be as specific as the workload allows. Loosen `subject_prefix` to `system:serviceaccount:inference:*` (the trailing `*` makes it a prefix match) only if every service account in the namespace should map to the same Anthropic service account. Add the rule’s `fdrl_...` ID to your pod’s `ANTHROPIC_FEDERATION_RULE_ID` environment variable.

## Acquire and use the token

The pod spec in [Configure Kubernetes](https://platform.claude.com/docs/en/manage-claude/wif-providers/kubernetes#configure-kubernetes) sets `ANTHROPIC_IDENTITY_TOKEN_FILE` to the projected mount path, along with `ANTHROPIC_FEDERATION_RULE_ID`, `ANTHROPIC_ORGANIZATION_ID`, `ANTHROPIC_SERVICE_ACCOUNT_ID`, and `ANTHROPIC_WORKSPACE_ID`. With those in place, the SDK reads the token from disk on every exchange and refreshes the Anthropic access token automatically.

<CodeGroup>
  ```bash cURL
  JWT=$(cat "$ANTHROPIC_IDENTITY_TOKEN_FILE")

  ACCESS_TOKEN=$(curl -sS https://api.anthropic.com/v1/oauth/token \
    -H "content-type: application/json" \
    -d @- <<JSON | jq -r .access_token
  {
    "grant_type": "urn:ietf:params:oauth:grant-type:jwt-bearer",
    "assertion": "$JWT",
    "federation_rule_id": "$ANTHROPIC_FEDERATION_RULE_ID",
    "organization_id": "$ANTHROPIC_ORGANIZATION_ID",
    "service_account_id": "$ANTHROPIC_SERVICE_ACCOUNT_ID",
    "workspace_id": "$ANTHROPIC_WORKSPACE_ID"
  }
  JSON
  )

  curl https://api.anthropic.com/v1/messages \
    -H "authorization: Bearer $ACCESS_TOKEN" \
    -H "anthropic-version: 2026-10-21" \
    -H "content-type: application/json" \
    -d '{
      "model": "claude-opus-5-6",
      "max_tokens": 1024,
      "messages": [{"role": "user", "content": "Hello, Claude"}]
    }'
  ```

  ```bash CLI
  # Reads ANTHROPIC_FEDERATION_RULE_ID, ANTHROPIC_ORGANIZATION_ID,
  # ANTHROPIC_SERVICE_ACCOUNT_ID, and ANTHROPIC_IDENTITY_TOKEN_FILE.
  # For a rule enabled for all workspaces or more than one, set ANTHROPIC_PROFILE
  # to a federation profile that sets workspace_id.
  ant messages create \
    --model claude-opus-5-6 \
    --max-tokens 1024 \
    --message '{role: user, content: "Hello, Claude"}'
  ```

  ```python Python
  import anthropic

  # Reads ANTHROPIC_IDENTITY_TOKEN_FILE, ANTHROPIC_FEDERATION_RULE_ID,
  # ANTHROPIC_ORGANIZATION_ID, ANTHROPIC_SERVICE_ACCOUNT_ID, and ANTHROPIC_WORKSPACE_ID
  # from the pod's environment.
  client = anthropic.Anthropic()

  message = client.messages.create(
      model="claude-opus-5-6",
      max_tokens=1024,
      messages=[{"role": "user", "content": "Hello, Claude"}],
  )
  print(next(block.text for block in message.content if block.type == "text"))
  ```

  ```typescript TypeScript
  import Anthropic from "@anthropic-ai/sdk";

  // Reads ANTHROPIC_IDENTITY_TOKEN_FILE, ANTHROPIC_FEDERATION_RULE_ID,
  // ANTHROPIC_ORGANIZATION_ID, ANTHROPIC_SERVICE_ACCOUNT_ID, and ANTHROPIC_WORKSPACE_ID
  // from the pod's environment.
  const client = new Anthropic();

  const message = await client.messages.create({
    model: "claude-opus-5-6",
    max_tokens: 1024,
    messages: [{ role: "user", content: "Hello, Claude" }]
  });
  for (const block of message.content) {
    if (block.type === "text") {
      console.log(block.text);
    }
  }
  ```

  ```csharp C#
  // Reads ANTHROPIC_IDENTITY_TOKEN_FILE, ANTHROPIC_FEDERATION_RULE_ID,
  // ANTHROPIC_ORGANIZATION_ID, ANTHROPIC_SERVICE_ACCOUNT_ID, and ANTHROPIC_WORKSPACE_ID
  // from the pod's environment.
  using var client = new AnthropicClient();

  var message = await client.Messages.Create(new()
  {
      Model = Model.ClaudeOpus5_6,
      MaxTokens = 1024,
      Messages = [new UserMessageParam { Content = "Hello, Claude" }],
  });
  foreach (var block in message.Content)
  {
      if (block.Value is TextBlock textBlock)
      {
          Console.WriteLine(textBlock.Text);
      }
  }
  ```

  ```go Go
  // Reads ANTHROPIC_IDENTITY_TOKEN_FILE, ANTHROPIC_FEDERATION_RULE_ID,
  // ANTHROPIC_ORGANIZATION_ID, ANTHROPIC_SERVICE_ACCOUNT_ID, and ANTHROPIC_WORKSPACE_ID
  // from the pod's environment.
  client := anthropic.NewClient()

  message, err := client.Messages.New(context.TODO(), anthropic.MessageNewParams{
  	Model:     anthropic.ModelClaudeOpus5_6,
  	MaxTokens: 1024,
  	Messages: []anthropic.MessageParam{
  		anthropic.NewUserMessage(anthropic.NewTextBlock("Hello, Claude")),
  	},
  })
  if err != nil {
  	panic(err)
  }
  for _, block := range message.Content {
  	if textBlock, ok := block.AsAny().(anthropic.TextBlock); ok {
  		fmt.Println(textBlock.Text)
  		break
  	}
  }
  ```

  ```java Java
  AnthropicClient client = AnthropicOkHttpClient.fromEnv();

  var message = client.messages().create(MessageCreateParams.builder()
      .model(Model.CLAUDE_OPUS_5_6)
      .maxTokens(1024)
      .addUserMessage("Hello, Claude")
      .build());

  IO.println(message.content());
  ```

  ```php PHP
  use Anthropic\Client;

  // Reads ANTHROPIC_FEDERATION_RULE_ID, ANTHROPIC_ORGANIZATION_ID,
  // ANTHROPIC_SERVICE_ACCOUNT_ID, ANTHROPIC_WORKSPACE_ID, and ANTHROPIC_IDENTITY_TOKEN_FILE
  $client = new Client();

  $message = $client->messages->create(
      model: 'claude-opus-5-6',
      maxTokens: 1024,
      messages: [['role' => 'user', 'content' => 'Hello, Claude']],
  );
  $textBlock = array_find($message->content, static fn ($block): bool => $block->type === 'text');
  echo $textBlock->text, PHP_EOL;
  ```

  ```ruby Ruby
  require "anthropic"

  # Reads ANTHROPIC_FEDERATION_RULE_ID, ANTHROPIC_ORGANIZATION_ID,
  # ANTHROPIC_SERVICE_ACCOUNT_ID, ANTHROPIC_WORKSPACE_ID, and ANTHROPIC_IDENTITY_TOKEN_FILE
  client = Anthropic::Client.new

  message = client.messages.create(
    model: "claude-opus-5-6",
    max_tokens: 1024,
    messages: [{role: "user", content: "Hello, Claude"}]
  )
  puts message.content.find { it.type == :text }.text
  ```

  ```rust Rust
  // Reads ANTHROPIC_IDENTITY_TOKEN_FILE, ANTHROPIC_FEDERATION_RULE_ID,
  // ANTHROPIC_ORGANIZATION_ID, ANTHROPIC_SERVICE_ACCOUNT_ID, and ANTHROPIC_WORKSPACE_ID
  // from the pod's environment.
  let client = Client::from_env()?;

  let question = MessageParam::user("Hello, Claude");
  let params = MessageCreateParams::builder()
      .model(Model::ClaudeOpus5_6)
      .max_tokens(1024)
      .messages([question])
      .build();
  let message = client.messages().create(params).await?;
  println!("{}", message.text());
  ```
</CodeGroup>

## Verify the setup

A successful exchange returns an `access_token` starting with `sk-ant-oat01-` and an `expires_in` value in seconds. If the exchange fails with the opaque `401` `authentication_error` response (message `Authentication failed`), check the [authentication history page](https://platform.claude.com/keys/workload-identity?tab=history) in the Claude Console for the deny reason. Then see [Troubleshoot a failed exchange](https://platform.claude.com/docs/en/manage-claude/wif-reference#troubleshoot-a-failed-exchange). The most common Kubernetes-side cause is a JWKS key mismatch (for `inline` mode, refetch with `kubectl get --raw /openid/v1/jwks` and update the issuer).

## Scope your rule

<Warning>
  A `subject_prefix` of `system:serviceaccount:*` matches every service account in the cluster, so any pod can obtain a federated Anthropic token. Without an `audience` matcher, the rule also matches the cluster’s default-audience tokens, which every pod already has projected.
</Warning>

Lock the rule’s `match` block to the narrowest scope that fits your use case:

* **Pin namespace and service-account name:** Use the full `system:serviceaccount:<namespace>:<name>` value with no trailing `*`.
* **Always set an audience:** Require `audience` on the rule and set the same value on the pod’s `serviceAccountToken` projection so Anthropic rejects default-audience tokens.
* **Use a separate rule for each namespace:** Create a distinct rule and Anthropic service account for each namespace rather than widening one rule.
* **Scope inline-JWKS issuers to one cluster:** When several clusters share an issuer URL, register each cluster’s JWKS as its own federation issuer and bind rules to that issuer only.

## Next steps

* [Workload Identity Federation](https://platform.claude.com/docs/en/manage-claude/workload-identity-federation): concepts, the token-exchange flow, and SDK configuration options.
* [WIF reference](https://platform.claude.com/docs/en/manage-claude/wif-reference): environment variables, JWKS source modes, and rule match modes.