---
title: Use WIF with Microsoft Entra ID
url: https://platform.claude.com/docs/en/manage-claude/wif-providers/azure
description: Authenticate Azure workloads to the Claude API with a managed identity or Entra Workload Identity.
---

Azure workloads authenticate to the Claude API by presenting a JSON Web Token (JWT) issued by Microsoft Entra ID, then exchanging it for a short-lived Anthropic access token. The setup follows the same shape on every Azure platform:

1. **Register the token audience:** Create one app registration in your Microsoft Entra tenant to represent the Claude API audience. Every workload in the tenant requests Entra tokens for it.
2. **Set up the identity for your platform:** Use a managed identity on VMs, VM Scale Sets, App Service, Functions, and Container Apps, or Entra Workload Identity on Azure Kubernetes Service (AKS).
3. **Configure Anthropic:** Register your tenant’s Entra issuer, create a service account, and write a federation rule that matches the token’s claims.
4. **Exchange at runtime:** Your workload exchanges its Entra-issued token at `POST /v1/oauth/token` for an `sk-ant-oat01-...` Anthropic access token and calls Claude with it.

On both paths the token you present to Anthropic carries your tenant-specific Entra issuer and the managed identity’s object ID in the `sub` and `oid` claims. Only how the workload obtains that token differs. For VMs, VM Scale Sets, App Service, Functions, and Container Apps, see [Use a managed identity](https://platform.claude.com/docs/en/manage-claude/wif-providers/azure#use-a-managed-identity). For AKS, see [Use Entra Workload Identity on AKS](https://platform.claude.com/docs/en/manage-claude/wif-providers/azure#use-entra-workload-identity-on-aks).

## Prerequisites

* Familiarity with [Workload Identity Federation (WIF) concepts](https://platform.claude.com/docs/en/manage-claude/workload-identity-federation#concepts): service accounts, federation issuers, and federation rules.
* An Azure subscription with permission to assign managed identities (or configure Entra Workload Identity on AKS).
* Permission to create one app registration and service principal in your Microsoft Entra tenant (the shared Claude API audience). Entra only issues tokens for an audience that exists in the tenant, so the [Register the token audience](https://platform.claude.com/docs/en/manage-claude/wif-providers/azure#register-the-token-audience) step is required before any token request succeeds.
* Your Microsoft Entra tenant ID. Find it in the Azure portal under **Microsoft Entra ID → Overview → Tenant ID**.
* Permission to create service accounts, federation issuers, and federation rules in the Claude Console for your Anthropic organization.

## Register the token audience

Microsoft Entra ID only issues a token when the requested audience exists in your tenant as an app registration with a service principal. Create one app registration to represent the Claude API audience. Every workload in the tenant can request tokens for it. Without this registration, token requests fail with a “resource not found in tenant” error (`AADSTS50001` from the managed identity endpoints, `AADSTS500011` from the Entra token endpoint).

```bash
# Create the app registration that represents the Claude API audience.
APP_ID=$(az ad app create --display-name claude-api-federation --query appId -o tsv)

# Request v2.0 access tokens and set the api://<APP_ID> identifier URI.
az ad app update --id "$APP_ID" \
  --identifier-uris "api://$APP_ID" \
  --set api.requestedAccessTokenVersion=2

# Create the service principal so the audience resolves in your tenant.
az ad sp create --id "$APP_ID"
```

<Note>
  Use the `api://<APP_ID>` identifier URI format. Entra restricts `https://` identifier URIs to verified domains of your own tenant, so you cannot register a URI such as `https://api.anthropic.com` in most tenants. Entra accepts `api://<APP_ID>` everywhere. With `requestedAccessTokenVersion: 2`, tokens for this audience are v2.0, which is what this guide assumes. If you reuse an existing registration that emits v1.0 tokens, see [If your tokens are v1.0](https://platform.claude.com/docs/en/manage-claude/wif-providers/azure#if-your-tokens-are-v1-0).
</Note>

## Use a managed identity

Use this path when your workload runs on a VM, a VM Scale Set, App Service, Functions, or Container Apps. The workload requests an Entra-issued JWT for its assigned managed identity from the platform’s local token endpoint, then exchanges that JWT with Anthropic.

### Configure the managed identity

<Steps>
  <Step title="Attach a managed identity">
    Enable a system-assigned or user-assigned managed identity on your Azure resource. In the Azure portal, open the resource, go to **Identity**, and turn on **System assigned** (or attach a user-assigned identity).

    After you attach the identity, note its **Object (principal) ID**. This GUID appears as both the `sub` and `oid` claims in the issued token, and your Anthropic federation rule matches on it. You can find it on the resource’s **Identity** page. For a user-assigned identity, it is the **Object (principal) ID** on the managed identity resource’s **Overview** page. (A managed identity has only a service principal in Microsoft Entra ID, not an app registration.)
  </Step>

  <Step title="Find the platform’s token endpoint">
    The platform exposes a local token endpoint once you attach the identity:

    * **VMs and VM Scale Sets:** Azure Instance Metadata Service (IMDS) at `http://169.254.169.254/metadata/identity/oauth2/token` with the header `Metadata: true` and `api-version=2018-02-01`.
    * **App Service, Functions, and Container Apps:** The URL in the `IDENTITY_ENDPOINT` environment variable with the header `X-IDENTITY-HEADER` set to the value of `IDENTITY_HEADER`, and `api-version=2019-08-01`. IMDS is not reachable on these platforms.

    If the resource has more than one user-assigned managed identity, add `client_id=<IDENTITY_CLIENT_ID>` to the token request to select one. Azure recommends always specifying it. Without it, the outcome depends on whether the resource also has a system-assigned identity enabled. If it does, the request silently falls back to that identity and then fails your federation rule’s `oid` match. If it does not, the request fails outright as soon as you attach a second user-assigned identity.
  </Step>

  <Step title="Decode a sample token">
    Request a token from the endpoint and decode its payload to confirm the claims your federation rule needs to match. (For the decode command, see [Troubleshoot a failed exchange](https://platform.claude.com/docs/en/manage-claude/wif-reference#troubleshoot-a-failed-exchange).) A v2.0 token for a managed identity carries these claims:

    ```json
    {
      "iss": "https://login.microsoftonline.com/<TENANT_ID>/v2.0",
      "sub": "9f8e7d6c-1a2b-3c4d-5e6f-...",
      "aud": "<APP_ID>",
      "oid": "9f8e7d6c-1a2b-3c4d-5e6f-...",
      "tid": "<TENANT_ID>",
      "azp": "<IDENTITY_CLIENT_ID>",
      "ver": "2.0",
      "exp": 1775527120
    }
    ```

    | Claim | Value | Match this when |
    | ----- | ----- | ----- |
    | `oid` | The managed identity’s object ID, identical to `sub` | You want to authorize one specific managed identity. This is the default. The rule in [Configure Anthropic](https://platform.claude.com/docs/en/manage-claude/wif-providers/azure#configure-anthropic) matches it. |
    | `azp` | The calling identity’s client ID | You want to authorize every workload that shares one app registration. For a managed identity, `azp` is unique to that identity, so it is equivalent to `oid`. |
    | `aud` | The audience app registration’s client ID (the `<APP_ID>` GUID from [Register the token audience](https://platform.claude.com/docs/en/manage-claude/wif-providers/azure#register-the-token-audience)) | Always. The rule’s `audience` field must equal the token’s `aud` value exactly. |
    | `tid` | Your tenant ID | You want defense in depth. The issuer URL already pins the tenant. |

    If the decoded token’s `ver` claim is `1.0`, the claim names and values differ. See [If your tokens are v1.0](https://platform.claude.com/docs/en/manage-claude/wif-providers/azure#if-your-tokens-are-v1-0) before continuing.
  </Step>
</Steps>

### Configure Anthropic

In the Claude Console, go to the [Workload identity](https://platform.claude.com/keys/workload-identity) page (`platform.claude.com/keys/workload-identity`), click **Connect workload**, and select the **Microsoft Entra** tile. The wizard walks you through registering the issuer, creating a service account, and creating a federation rule.

The wizard creates these resources for you. Use the following values whether you enter them in the wizard or send them to the [Admin API](https://platform.claude.com/docs/en/manage-claude/wif-admin-api):

**Federation issuer:** Select **v2.0 (login.microsoftonline.com)** in the wizard’s **Token issuer** selector. (The selector defaults to v1. That default serves tenants whose existing registrations emit v1.0 tokens.) Entra publishes an OpenID Connect (OIDC) discovery document at the tenant-specific issuer URL, so use discovery mode. Each Microsoft Entra tenant you federate needs its own issuer record.

```json
{
  "name": "azure-prod-tenant",
  "issuer_url": "https://login.microsoftonline.com/<TENANT_ID>/v2.0",
  "jwks": { "type": "discovery" },
  "max_jwt_lifetime_seconds": 86400
}
```

<Warning>
  Managed identity workloads need `max_jwt_lifetime_seconds: 86400`. Azure issues managed identity tokens with up to 24 hours between `iat` and `exp`. It caches each resource’s token for that window and offers no way to force an early refresh. The issuer’s 1-hour default rejects those tokens, so the exchange fails with the opaque `401` `authentication_error` response (message `Authentication failed`). The **Connect workload** wizard’s **Microsoft Entra** tile creates the issuer with `max_jwt_lifetime_seconds` set to `7500` and provides no field to change it during creation. Complete the wizard, then open the **Issuers** tab on the [Workload identity](https://platform.claude.com/keys/workload-identity) page in the Claude Console, edit the issuer, and raise the value to `86400`. You can also update the issuer through the Admin API.
</Warning>

A longer accepted lifetime means a leaked Entra token stays exchangeable for longer. If a token leaks, disable the federation rule. A tight `oid` match limits which identities can exchange a token, as described in [Scope your rule](https://platform.claude.com/docs/en/manage-claude/wif-providers/azure#scope-your-rule).

**Federation rule:** Match on the managed identity’s object ID and your tenant ID. For the v2.0 tokens this guide configures, the `audience` value is the audience app registration’s client ID (the `<APP_ID>` GUID from [Register the token audience](https://platform.claude.com/docs/en/manage-claude/wif-providers/azure#register-the-token-audience)). Use the exact `aud` value from your decoded token.

```json
{
  "name": "azure-inference-worker",
  "issuer_id": "fdis_...",
  "match": {
    "audience": "<APP_ID>",
    "claims": {
      "oid": "9f8e7d6c-1a2b-3c4d-5e6f-...",
      "tid": "<TENANT_ID>"
    }
  },
  "target": {
    "type": "service_account",
    "service_account_id": "svac_..."
  },
  "workspace_id": "wrkspc_...",
  "oauth_scope": "workspace:developer",
  "token_lifetime_seconds": 600
}
```

`token_lifetime_seconds` is the lifetime of the Anthropic access token the exchange returns, not of the Entra token. The SDK refreshes the access token for you.

### Acquire and use the token

At runtime, your workload fetches its Entra token, exchanges it at `POST /v1/oauth/token`, and uses the returned access token to call Claude. The SDK handles the exchange and refresh loop when you supply `identity_token_provider` (typescript: `identityTokenProvider`; php: `identityProvider`; csharp: `IdentityTokenProvider`; go: `option.WithFederationTokenProvider()`; java: `IdentityTokenConfig`; rust: `.identity_token()`), as shown in the following examples. Where that option takes a token provider, the SDK calls it again for each refresh.

The samples fetch the managed identity token from the platform’s token endpoint. That endpoint is IMDS on VMs and VM Scale Sets, or the `IDENTITY_ENDPOINT` service on App Service, Functions, and Container Apps. Replace `<APP_ID>` in the `api://<APP_ID>` resource value with the audience app registration’s client ID from [Register the token audience](https://platform.claude.com/docs/en/manage-claude/wif-providers/azure#register-the-token-audience).

<Tip>
  If your workload already uses the Azure Identity client library, get the Entra token from it (`DefaultAzureCredential` with the scope `api://<APP_ID>/.default`) instead of calling the token endpoints directly. Supply it to `identity_token_provider` (typescript: `identityTokenProvider`; php: `identityProvider`; csharp: `IdentityTokenProvider`; go: `option.WithFederationTokenProvider()`; java: `IdentityTokenConfig`; rust: `.identity_token()`) the way the examples do. The library selects the correct endpoint on every Azure platform, including AKS with Entra Workload Identity.
</Tip>

<CodeGroup>
  ```bash cURL
  # 1. Fetch the Entra-issued token (managed identity).
  #    On a VM or VM Scale Set, use IMDS. With multiple user-assigned
  #    identities, append &client_id=<IDENTITY_CLIENT_ID>.
  ENTRA_TOKEN=$(curl -sS -H "Metadata: true" \
    "http://169.254.169.254/metadata/identity/oauth2/token?api-version=2018-02-01&resource=api://<APP_ID>" \
    | jq -r .access_token)

  #    On App Service, Functions, or Container Apps, use the local token
  #    service instead (IMDS is not reachable there):
  # ENTRA_TOKEN=$(curl -sS -H "X-IDENTITY-HEADER: $IDENTITY_HEADER" \
  #   "$IDENTITY_ENDPOINT?api-version=2019-08-01&resource=api://<APP_ID>" \
  #   | jq -r .access_token)

  #    For AKS with Entra Workload Identity, use the two-hop exchange in the
  #    "Use Entra Workload Identity on AKS" section instead.

  # 2. Exchange it for an Anthropic access token.
  RESPONSE=$(curl -sS https://api.anthropic.com/v1/oauth/token \
    -H "content-type: application/json" \
    -d @- <<JSON
  {
    "grant_type": "urn:ietf:params:oauth:grant-type:jwt-bearer",
    "assertion": "$ENTRA_TOKEN",
    "federation_rule_id": "$ANTHROPIC_FEDERATION_RULE_ID",
    "organization_id": "$ANTHROPIC_ORGANIZATION_ID",
    "service_account_id": "$ANTHROPIC_SERVICE_ACCOUNT_ID",
    "workspace_id": "$ANTHROPIC_WORKSPACE_ID"
  }
  JSON
  )

  ACCESS_TOKEN=$(jq -r .access_token <<<"$RESPONSE")

  # 3. Call the Claude API with the access token.
  curl https://api.anthropic.com/v1/messages \
    -H "authorization: Bearer $ACCESS_TOKEN" \
    -H "anthropic-version: 2026-10-21" \
    -H "content-type: application/json" \
    -d '{
      "model": "claude-opus-5-6",
      "max_tokens": 1024,
      "messages": [{"role": "user", "content": "Hello from Azure"}]
    }'
  ```

  ```bash CLI
  # Write the Entra-issued access token to a file the CLI can read.
  # Shown for a VM or VM Scale Set (IMDS). On App Service, Functions, or
  # Container Apps, fetch from "$IDENTITY_ENDPOINT?api-version=2019-08-01&resource=api://<APP_ID>"
  # with -H "X-IDENTITY-HEADER: $IDENTITY_HEADER" instead.
  # With multiple user-assigned identities, append &client_id=<IDENTITY_CLIENT_ID>.
  export ANTHROPIC_IDENTITY_TOKEN_FILE=$(mktemp)
  trap 'rm -f "$ANTHROPIC_IDENTITY_TOKEN_FILE"' EXIT
  curl -sS -H "Metadata: true" \
    "http://169.254.169.254/metadata/identity/oauth2/token?api-version=2018-02-01&resource=api://<APP_ID>" \
    | jq -r .access_token > "$ANTHROPIC_IDENTITY_TOKEN_FILE"

  # ANTHROPIC_FEDERATION_RULE_ID, ANTHROPIC_ORGANIZATION_ID, and
  # ANTHROPIC_SERVICE_ACCOUNT_ID are read from the environment.
  # For a rule enabled for all workspaces or more than one, set ANTHROPIC_PROFILE
  # to a federation profile that sets workspace_id.
  ant messages create \
    --model claude-opus-5-6 \
    --max-tokens 1024 \
    --message '{role: user, content: "Hello from Azure"}'
  ```

  ```python Python
  import os

  import anthropic
  import requests
  from anthropic import WorkloadIdentityCredentials

  # The audience app registration's identifier URI (see Register the token audience).
  AUDIENCE = "api://<APP_ID>"


  def fetch_entra_token() -> str:
      """Fetch a managed identity token from the platform's token endpoint."""
      # With multiple user-assigned identities, add client_id=<IDENTITY_CLIENT_ID>
      # to the request params to select one.
      if endpoint := os.environ.get("IDENTITY_ENDPOINT"):
          # App Service, Functions, Container Apps
          response = requests.get(
              endpoint,
              headers={"X-IDENTITY-HEADER": os.environ["IDENTITY_HEADER"]},
              params={"api-version": "2019-08-01", "resource": AUDIENCE},
              timeout=5,
          )
      else:
          # VM or VM Scale Set: Azure Instance Metadata Service (IMDS)
          response = requests.get(
              "http://169.254.169.254/metadata/identity/oauth2/token",
              headers={"Metadata": "true"},
              params={"api-version": "2018-02-01", "resource": AUDIENCE},
              timeout=5,
          )
      response.raise_for_status()
      return response.json()["access_token"]


  client = anthropic.Anthropic(
      credentials=WorkloadIdentityCredentials(
          identity_token_provider=fetch_entra_token,
          federation_rule_id=os.environ["ANTHROPIC_FEDERATION_RULE_ID"],
          organization_id=os.environ["ANTHROPIC_ORGANIZATION_ID"],
          service_account_id=os.environ["ANTHROPIC_SERVICE_ACCOUNT_ID"],
          workspace_id=os.environ.get("ANTHROPIC_WORKSPACE_ID"),
      ),
  )

  message = client.messages.create(
      model="claude-opus-5-6",
      max_tokens=1024,
      messages=[{"role": "user", "content": "Hello from Azure"}],
  )
  print(next(block.text for block in message.content if block.type == "text"))
  ```

  ```typescript TypeScript
  import Anthropic from "@anthropic-ai/sdk";
  import { oidcFederationProvider } from "@anthropic-ai/sdk/lib/credentials/oidc-federation";

  // The audience app registration's identifier URI (see Register the token audience).
  const AUDIENCE = "api://<APP_ID>";

  async function fetchEntraToken(): Promise<string> {
    // App Service, Functions, and Container Apps inject IDENTITY_ENDPOINT;
    // VMs and VM Scale Sets use IMDS.
    // With multiple user-assigned identities, append &client_id=<IDENTITY_CLIENT_ID>.
    const identityEndpoint = process.env.IDENTITY_ENDPOINT;
    const url = identityEndpoint
      ? `${identityEndpoint}?api-version=2019-08-01&resource=${AUDIENCE}`
      : `http://169.254.169.254/metadata/identity/oauth2/token?api-version=2018-02-01&resource=${AUDIENCE}`;
    const headers: Record<string, string> = identityEndpoint
      ? { "X-IDENTITY-HEADER": process.env.IDENTITY_HEADER! }
      : { Metadata: "true" };
    const response = await fetch(url, { headers });
    const body = (await response.json()) as { access_token: string };
    return body.access_token;
  }

  const client = new Anthropic({
    credentials: oidcFederationProvider({
      identityTokenProvider: fetchEntraToken,
      federationRuleId: process.env.ANTHROPIC_FEDERATION_RULE_ID!,
      organizationId: process.env.ANTHROPIC_ORGANIZATION_ID!,
      serviceAccountId: process.env.ANTHROPIC_SERVICE_ACCOUNT_ID,
      workspaceId: process.env.ANTHROPIC_WORKSPACE_ID,
      baseURL: "https://api.anthropic.com",
      fetch
    })
  });

  const message = await client.messages.create({
    model: "claude-opus-5-6",
    max_tokens: 1024,
    messages: [{ role: "user", content: "Hello from Azure" }]
  });
  for (const block of message.content) {
    if (block.type === "text") {
      console.log(block.text);
    }
  }
  ```

  ```csharp C#
  using Anthropic.Credentials;
  // ...

  var credentials = new WorkloadIdentityCredentials(new WorkloadIdentityOptions
  {
      FederationRuleId = Environment.GetEnvironmentVariable("ANTHROPIC_FEDERATION_RULE_ID")!,
      OrganizationId = Environment.GetEnvironmentVariable("ANTHROPIC_ORGANIZATION_ID"),
      ServiceAccountId = Environment.GetEnvironmentVariable("ANTHROPIC_SERVICE_ACCOUNT_ID"),
      WorkspaceId = Environment.GetEnvironmentVariable("ANTHROPIC_WORKSPACE_ID"),
      IdentityTokenProvider = new EntraTokenProvider(),
  });
  using var client = new AnthropicClient(new ClientOptions { Credentials = credentials });

  var message = await client.Messages.Create(new()
  {
      Model = Model.ClaudeOpus5_6,
      MaxTokens = 1024,
      Messages = [new UserMessageParam { Content = "Hello from Azure" }],
  });
  foreach (var block in message.Content)
  {
      if (block.Value is TextBlock textBlock)
      {
          Console.WriteLine(textBlock.Text);
      }
  }

  class EntraTokenProvider : IIdentityTokenProvider
  {
      // The audience app registration's identifier URI (see Register the token audience).
      private const string Audience = "api://<APP_ID>";

      private static readonly HttpClient httpClient = new();

      public async Task<string> GetIdentityTokenAsync(CancellationToken ct = default)
      {
          // App Service, Functions, and Container Apps inject IDENTITY_ENDPOINT;
          // VMs and VM Scale Sets use IMDS.
          // With multiple user-assigned identities, append &client_id=<IDENTITY_CLIENT_ID>.
          var identityEndpoint = Environment.GetEnvironmentVariable("IDENTITY_ENDPOINT");
          using var request = identityEndpoint is not null
              ? new HttpRequestMessage(HttpMethod.Get,
                  $"{identityEndpoint}?api-version=2019-08-01&resource={Audience}")
              {
                  Headers = { { "X-IDENTITY-HEADER", Environment.GetEnvironmentVariable("IDENTITY_HEADER") } },
              }
              : new HttpRequestMessage(HttpMethod.Get,
                  $"http://169.254.169.254/metadata/identity/oauth2/token?api-version=2018-02-01&resource={Audience}")
              {
                  Headers = { { "Metadata", "true" } },
              };
          using var response = await httpClient.SendAsync(request, ct);
          response.EnsureSuccessStatusCode();
          using var json = await JsonDocument.ParseAsync(
              await response.Content.ReadAsStreamAsync(ct), default, ct);
          return json.RootElement.GetProperty("access_token").GetString()!;
      }
  }
  ```

  ```go Go
  package main

  import (
  	"context"
  	"encoding/json"
  	"fmt"
  	"net/http"
  	"os"

  	"github.com/anthropics/anthropic-sdk-go/v2"
  	"github.com/anthropics/anthropic-sdk-go/v2/option"
  )

  // The audience app registration's identifier URI (see Register the token audience).
  const audience = "api://<APP_ID>"

  // fetchEntraToken fetches a managed identity token from the platform's token
  // endpoint: IMDS on VMs and VM Scale Sets, or the IDENTITY_ENDPOINT service
  // on App Service, Functions, and Container Apps.
  func fetchEntraToken(ctx context.Context) (string, error) {
  	// With multiple user-assigned identities, append &client_id=<IDENTITY_CLIENT_ID>.
  	tokenURL := "http://169.254.169.254/metadata/identity/oauth2/token" +
  		"?api-version=2018-02-01&resource=" + audience
  	header, value := "Metadata", "true"
  	if endpoint := os.Getenv("IDENTITY_ENDPOINT"); endpoint != "" {
  		tokenURL = endpoint + "?api-version=2019-08-01&resource=" + audience
  		header, value = "X-IDENTITY-HEADER", os.Getenv("IDENTITY_HEADER")
  	}
  	req, err := http.NewRequestWithContext(ctx, http.MethodGet, tokenURL, nil)
  	if err != nil {
  		return "", err
  	}
  	req.Header.Set(header, value)
  	resp, err := http.DefaultClient.Do(req)
  	if err != nil {
  		return "", fmt.Errorf("call token endpoint: %w", err)
  	}
  	defer resp.Body.Close()
  	var body struct {
  		AccessToken string `json:"access_token"`
  	}
  	if err := json.NewDecoder(resp.Body).Decode(&body); err != nil {
  		return "", fmt.Errorf("decode token response: %w", err)
  	}
  	return body.AccessToken, nil
  }

  func main() {
  	client := anthropic.NewClient(
  		option.WithFederationTokenProvider(option.IdentityTokenFunc(fetchEntraToken), option.FederationOptions{
  			FederationRuleID: os.Getenv("ANTHROPIC_FEDERATION_RULE_ID"),
  			OrganizationID:   os.Getenv("ANTHROPIC_ORGANIZATION_ID"),
  			ServiceAccountID: os.Getenv("ANTHROPIC_SERVICE_ACCOUNT_ID"),
  			WorkspaceID:      os.Getenv("ANTHROPIC_WORKSPACE_ID"),
  		}),
  	)

  	message, err := client.Messages.New(context.TODO(), anthropic.MessageNewParams{
  		Model:     anthropic.ModelClaudeOpus5_6,
  		MaxTokens: 1024,
  		Messages: []anthropic.MessageParam{
  			anthropic.NewUserMessage(anthropic.NewTextBlock("Hello from Azure")),
  		},
  	})
  	if err != nil {
  		panic(err)
  	}
  	for _, block := range message.Content {
  		if textBlock, ok := block.AsAny().(anthropic.TextBlock); ok {
  			fmt.Println(textBlock.Text)
  			break
  		}
  	}
  }
  ```

  ```java Java
  import com.anthropic.config.AuthenticationConfig;
  import com.anthropic.config.AuthenticationType;
  import com.anthropic.config.IdentityTokenConfig;
  import com.anthropic.config.InMemoryProfileConfigProvider;
  import com.anthropic.config.ProfileConfig;
  // ...
  import com.fasterxml.jackson.databind.ObjectMapper;
  import java.net.URI;
  import java.net.http.HttpClient;
  import java.net.http.HttpRequest;
  import java.net.http.HttpResponse;

  void main() throws Exception {
      HttpClient http = HttpClient.newHttpClient();
      // The audience app registration's identifier URI (see Register the token audience).
      String audience = "api://<APP_ID>";
      // App Service, Functions, and Container Apps inject IDENTITY_ENDPOINT;
      // VMs and VM Scale Sets use IMDS.
      // With multiple user-assigned identities, append &client_id=<IDENTITY_CLIENT_ID>.
      String identityEndpoint = System.getenv("IDENTITY_ENDPOINT");
      HttpRequest tokenRequest = identityEndpoint != null
          ? HttpRequest.newBuilder(URI.create(identityEndpoint + "?api-version=2019-08-01&resource=" + audience))
              .header("X-IDENTITY-HEADER", System.getenv("IDENTITY_HEADER"))
              .build()
          : HttpRequest.newBuilder(URI.create("http://169.254.169.254/metadata/identity/oauth2/token?api-version=2018-02-01&resource=" + audience))
              .header("Metadata", "true")
              .build();

      // The Java SDK takes the token itself or a file path, not a function; with
      // source("value"), path(...) holds the token. The SDK sends that same token
      // at every refresh of the Anthropic access token, which fails once it has
      // expired or, if it has a jti claim, been used. For a longer-running
      // process, pass source("file") and write a new token to the file before
      // each refresh.
      var response = http.send(tokenRequest, HttpResponse.BodyHandlers.ofString());
      String entraToken = new ObjectMapper().readTree(response.body()).get("access_token").asText();

      AnthropicClient client = AnthropicOkHttpClient.builder()
          .configurationProvider(InMemoryProfileConfigProvider.of(ProfileConfig.builder()
              .organizationId(System.getenv("ANTHROPIC_ORGANIZATION_ID"))
              .workspaceId(System.getenv("ANTHROPIC_WORKSPACE_ID"))
              .authentication(AuthenticationConfig.builder()
                  .type(AuthenticationType.OIDC_FEDERATION)
                  .federationRuleId(System.getenv("ANTHROPIC_FEDERATION_RULE_ID"))
                  .serviceAccountId(System.getenv("ANTHROPIC_SERVICE_ACCOUNT_ID"))
                  .identityToken(IdentityTokenConfig.builder()
                      .source("value")
                      .path(entraToken)
                      .build())
                  .build())
              .build()))
          .build();

      var message = client.messages().create(MessageCreateParams.builder()
          .model(Model.CLAUDE_OPUS_5_6)
          .maxTokens(1024)
          .addUserMessage("Hello from Azure")
          .build());

      IO.println(message.content());
  }
  ```

  ```php PHP
  use Anthropic\Client;
  use Anthropic\Lib\Credentials\CredentialResult;
  use Anthropic\Lib\Credentials\IdentityTokenProvider;
  use Anthropic\Lib\Credentials\TokenCache;
  use Anthropic\Lib\Credentials\WorkloadIdentityCredentials;
  use Anthropic\Messages\Model;

  // The audience app registration's identifier URI (see Register the token audience).
  const AUDIENCE = 'api://<APP_ID>';

  class EntraIdentityToken implements IdentityTokenProvider
  {
      public function getIdentityToken(): string
      {
          // App Service, Functions, and Container Apps inject IDENTITY_ENDPOINT;
          // VMs and VM Scale Sets use IMDS.
          // With multiple user-assigned identities, append &client_id=<IDENTITY_CLIENT_ID>.
          $identityEndpoint = getenv('IDENTITY_ENDPOINT');
          if ($identityEndpoint !== false) {
              $url = $identityEndpoint . '?api-version=2019-08-01&resource=' . AUDIENCE;
              $header = 'X-IDENTITY-HEADER: ' . getenv('IDENTITY_HEADER');
          } else {
              $url = 'http://169.254.169.254/metadata/identity/oauth2/token?api-version=2018-02-01&resource=' . AUDIENCE;
              $header = 'Metadata: true';
          }
          $context = stream_context_create([
              'http' => ['header' => $header . "\r\n"],
          ]);
          $body = json_decode(file_get_contents($url, false, $context), true);
          return $body['access_token'];
      }
  }

  $credentials = new CredentialResult(
      provider: new TokenCache(new WorkloadIdentityCredentials(
          identityProvider: new EntraIdentityToken(),
          federationRuleId: getenv('ANTHROPIC_FEDERATION_RULE_ID'),
          organizationId: getenv('ANTHROPIC_ORGANIZATION_ID'),
          serviceAccountId: getenv('ANTHROPIC_SERVICE_ACCOUNT_ID'),
          workspaceId: getenv('ANTHROPIC_WORKSPACE_ID') ?: null,
      )),
  );
  $client = new Client(credentials: $credentials);

  $message = $client->messages->create(
      model: Model::CLAUDE_OPUS_5_6,
      maxTokens: 1024,
      messages: [['role' => 'user', 'content' => 'Hello from Azure']],
  );
  $textBlock = array_find($message->content, static fn ($block): bool => $block instanceof \Anthropic\Messages\TextBlock);
  echo $textBlock->text, PHP_EOL;
  ```

  ```ruby Ruby
  require "anthropic"
  require "json"
  require "net/http"

  # The audience app registration's identifier URI (see Register the token audience).
  AUDIENCE = "api://<APP_ID>"

  def fetch_entra_token
    # App Service, Functions, and Container Apps inject IDENTITY_ENDPOINT;
    # VMs and VM Scale Sets use IMDS.
    # With multiple user-assigned identities, append &client_id=<IDENTITY_CLIENT_ID>.
    if (endpoint = ENV["IDENTITY_ENDPOINT"])
      url = "#{endpoint}?api-version=2019-08-01&resource=#{AUDIENCE}"
      headers = {"X-IDENTITY-HEADER" => ENV.fetch("IDENTITY_HEADER")}
    else
      url = "http://169.254.169.254/metadata/identity/oauth2/token?api-version=2018-02-01&resource=#{AUDIENCE}"
      headers = {"Metadata" => "true"}
    end
    response = Net::HTTP.get(URI(url), headers)
    JSON.parse(response).fetch("access_token")
  end

  credentials = Anthropic::Credentials::WorkloadIdentity.new(
    identity_token_provider: -> { fetch_entra_token },
    federation_rule_id: ENV.fetch("ANTHROPIC_FEDERATION_RULE_ID"),
    organization_id: ENV.fetch("ANTHROPIC_ORGANIZATION_ID"),
    service_account_id: ENV.fetch("ANTHROPIC_SERVICE_ACCOUNT_ID"),
    workspace_id: ENV["ANTHROPIC_WORKSPACE_ID"]
  )
  client = Anthropic::Client.new(credentials: credentials)

  message = client.messages.create(
    model: Anthropic::Model::CLAUDE_OPUS_5_6,
    max_tokens: 1024,
    messages: [{role: "user", content: "Hello from Azure"}]
  )
  puts message.content.find { |block| block.is_a?(Anthropic::Models::TextBlock) }.text
  ```

  ```rust Rust
  // cargo add reqwest --features json,query
  use std::{env, time::Duration};

  use anthropic::{
      ClientBuilder,
      credentials::{IdentityToken, WorkloadIdentity},
      types::messages::{MessageCreateParams, MessageParam, Model},
  };

  // The audience app registration's identifier URI (see Register the token audience).
  const AUDIENCE: &str = "api://<APP_ID>";

  #[derive(serde::Deserialize)]
  struct TokenResponse {
      access_token: String,
  }

  /// Fetches a managed identity token from the platform's token endpoint.
  async fn fetch_entra_token() -> anyhow::Result<String> {
      let http = reqwest::Client::new();
      // With multiple user-assigned identities, add client_id=<IDENTITY_CLIENT_ID>
      // to the query to select one.
      let request = if let Ok(endpoint) = env::var("IDENTITY_ENDPOINT") {
          // App Service, Functions, Container Apps
          http.get(endpoint)
              .header("X-IDENTITY-HEADER", env::var("IDENTITY_HEADER")?)
              .query(&[("api-version", "2019-08-01"), ("resource", AUDIENCE)])
      } else {
          // VM or VM Scale Set: Azure Instance Metadata Service (IMDS)
          http.get("http://169.254.169.254/metadata/identity/oauth2/token")
              .header("Metadata", "true")
              .query(&[("api-version", "2018-02-01"), ("resource", AUDIENCE)])
      };
      let response = request.timeout(Duration::from_secs(5)).send().await?;
      let token: TokenResponse = response.error_for_status()?.json().await?;
      Ok(token.access_token)
  }

  #[tokio::main]
  async fn main() -> anyhow::Result<()> {
      let workload = WorkloadIdentity::builder()
          .identity_token(IdentityToken::from_fn(fetch_entra_token))
          .federation_rule_id(env::var("ANTHROPIC_FEDERATION_RULE_ID")?)
          .organization_id(env::var("ANTHROPIC_ORGANIZATION_ID")?)
          .service_account_id(env::var("ANTHROPIC_SERVICE_ACCOUNT_ID")?)
          .workspace_id(env::var("ANTHROPIC_WORKSPACE_ID").unwrap_or_default())
          .build();
      let client = ClientBuilder::from_env().credentials(workload).build()?;

      let question = MessageParam::user("Hello from Azure");
      let params = MessageCreateParams::builder()
          .model(Model::ClaudeOpus5_6)
          .max_tokens(1024)
          .messages([question])
          .build();
      let message = client.messages().create(params).await?;
      println!("{}", message.text());
      Ok(())
  }
  ```
</CodeGroup>

### Verify the setup

From your Azure resource, run the sample in [Acquire and use the token](https://platform.claude.com/docs/en/manage-claude/wif-providers/azure#acquire-and-use-the-token). A successful exchange returns a `200` with an `access_token` starting with `sk-ant-oat01-` and an `expires_in` value in seconds. If the exchange fails with the opaque `401` `authentication_error` response (message `Authentication failed`), check the [authentication history page](https://platform.claude.com/keys/workload-identity?tab=history) in the Claude Console for the deny reason. Then decode the Entra token (see [Troubleshoot a failed exchange](https://platform.claude.com/docs/en/manage-claude/wif-reference#troubleshoot-a-failed-exchange) for the command) and check the most common Azure-side causes:

* **Issuer mismatch:** The registered `issuer_url` must match the token’s `iss` claim exactly. A v2.0 token carries `https://login.microsoftonline.com/<TENANT_ID>/v2.0`. If the decoded `ver` claim is `1.0`, see [If your tokens are v1.0](https://platform.claude.com/docs/en/manage-claude/wif-providers/azure#if-your-tokens-are-v1-0).
* **Token lifetime:** Managed identity tokens carry up to 24 hours between `iat` and `exp`. If the issuer has the wizard’s `7500` (or the 1-hour default), raise `max_jwt_lifetime_seconds` to `86400` as described in [Configure Anthropic](https://platform.claude.com/docs/en/manage-claude/wif-providers/azure#configure-anthropic).
* **Audience mismatch:** The rule’s `audience` must equal the token’s `aud` exactly: the audience app registration’s client ID for the v2.0 tokens this guide configures.
* **Claim name mismatch:** A rule that matches on a claim the token does not carry never passes. A v1.0 token carries the client ID in `appid`, not `azp`. See [If your tokens are v1.0](https://platform.claude.com/docs/en/manage-claude/wif-providers/azure#if-your-tokens-are-v1-0).

## Use Entra Workload Identity on AKS

Use this path when your workload runs in an AKS pod. Entra Workload Identity federates a Kubernetes service account with a user-assigned managed identity. Kubernetes projects a service account token (signed by the AKS cluster’s OIDC issuer) into the pod at the path in `AZURE_FEDERATED_TOKEN_FILE`. That projected token is not an Entra-issued token. To stay on the Entra-mediated path described on this page, the workload performs a two-hop exchange. First, it redeems the projected token at `https://login.microsoftonline.com/<TENANT_ID>/oauth2/v2.0/token` (federated `client_credentials` grant) for an Entra-issued access token. Then it passes that Entra token to the SDK as the identity token.

<Tip>
  AKS pods can alternatively skip the Entra exchange and present the Kubernetes-projected service account token to Anthropic directly. That path registers your AKS cluster’s OIDC issuer with Anthropic instead of your Entra tenant. See [Use WIF with Kubernetes](https://platform.claude.com/docs/en/manage-claude/wif-providers/kubernetes) for that flow.
</Tip>

### Configure Entra Workload Identity

<Steps>
  <Step title="Enable the OIDC issuer and workload identity on your cluster">
    Enabling workload identity installs the `azure-workload-identity` mutating webhook for you. Deploy it manually only on non-AKS clusters. Capture the cluster’s OIDC issuer URL for the federated credential you create in a later step.

    ```bash
    az aks update \
      --resource-group <RESOURCE_GROUP> \
      --name <CLUSTER_NAME> \
      --enable-oidc-issuer \
      --enable-workload-identity

    AKS_OIDC_ISSUER=$(az aks show \
      --resource-group <RESOURCE_GROUP> \
      --name <CLUSTER_NAME> \
      --query oidcIssuerProfile.issuerUrl -o tsv)
    ```
  </Step>

  <Step title="Create a user-assigned managed identity">
    Capture two values from the identity. The **Client ID** goes into the service account annotation, and the webhook injects it into the pod as `AZURE_CLIENT_ID`. The **Object (principal) ID** appears as the `oid` claim that your Anthropic federation rule matches.

    ```bash
    az identity create \
      --resource-group <RESOURCE_GROUP> \
      --name claude-inference-identity \
      --location <LOCATION>

    # Goes in the service account annotation; injected into the pod as AZURE_CLIENT_ID.
    IDENTITY_CLIENT_ID=$(az identity show \
      --resource-group <RESOURCE_GROUP> \
      --name claude-inference-identity \
      --query clientId -o tsv)

    # Appears as the oid claim that your federation rule matches.
    IDENTITY_OBJECT_ID=$(az identity show \
      --resource-group <RESOURCE_GROUP> \
      --name claude-inference-identity \
      --query principalId -o tsv)
    ```
  </Step>

  <Step title="Create the annotated Kubernetes service account">
    The `azure-workload-identity` webhook reads the `azure.workload.identity/client-id` annotation to inject `AZURE_CLIENT_ID` into the pod. The samples in [Acquire and use the token on AKS](https://platform.claude.com/docs/en/manage-claude/wif-providers/azure#acquire-and-use-the-token-2) read it from the environment.

    ```yaml
    apiVersion: v1
    kind: ServiceAccount
    metadata:
      name: claude-inference
      namespace: inference
      annotations:
        azure.workload.identity/client-id: <IDENTITY_CLIENT_ID>
    ```
  </Step>

  <Step title="Create the federated credential on the managed identity">
    The federated credential trusts your cluster’s OIDC issuer for that specific service account. The `--audience api://AzureADTokenExchange` value is Entra’s fixed audience for incoming Kubernetes service account tokens. It is unrelated to the Claude API audience you registered earlier.

    ```bash
    az identity federated-credential create \
      --resource-group <RESOURCE_GROUP> \
      --identity-name claude-inference-identity \
      --name claude-inference-aks \
      --issuer "$AKS_OIDC_ISSUER" \
      --subject system:serviceaccount:inference:claude-inference \
      --audience api://AzureADTokenExchange
    ```
  </Step>

  <Step title="Label the pod and set its service account">
    The pod must carry the `azure.workload.identity/use: "true"` label and run as the annotated service account. The webhook then injects `AZURE_FEDERATED_TOKEN_FILE`, `AZURE_CLIENT_ID`, and `AZURE_TENANT_ID` into the pod. The file at `AZURE_FEDERATED_TOKEN_FILE` contains the Kubernetes-projected service account token, signed by the AKS cluster’s OIDC issuer.

    ```yaml
    apiVersion: v1
    kind: Pod
    metadata:
      name: inference-worker
      namespace: inference
      labels:
        azure.workload.identity/use: "true"
    spec:
      serviceAccountName: claude-inference
      containers:
        - name: app
          image: your-registry/inference-worker:latest
    ```
  </Step>

  <Step title="Decode a sample token">
    The token your Anthropic federation rule sees is not the projected file. It is the Entra-issued token returned by the `client_credentials` exchange. From inside a labeled pod, fetch the Entra token as shown in [Acquire and use the token on AKS](https://platform.claude.com/docs/en/manage-claude/wif-providers/azure#acquire-and-use-the-token-2) and decode the result. It carries the same claim shape as the managed identity path:

    ```json
    {
      "iss": "https://login.microsoftonline.com/<TENANT_ID>/v2.0",
      "sub": "9f8e7d6c-1a2b-3c4d-5e6f-...",
      "aud": "<APP_ID>",
      "oid": "9f8e7d6c-1a2b-3c4d-5e6f-...",
      "tid": "<TENANT_ID>",
      "azp": "<IDENTITY_CLIENT_ID>",
      "ver": "2.0",
      "exp": 1775527120
    }
    ```

    `sub` and `oid` are the managed identity’s object ID, `aud` is the audience app registration’s client ID, and `azp` is the managed identity’s client ID (the value of `AZURE_CLIENT_ID`). The lifetime differs from the managed identity path. `client_credentials` tokens default to a random 60- to 90-minute window between `iat` and `exp`, not 24 hours.
  </Step>
</Steps>

### Configure Anthropic

In the Claude Console, go to the [Workload identity](https://platform.claude.com/keys/workload-identity) page (`platform.claude.com/keys/workload-identity`), click **Connect workload**, and select the **Microsoft Entra** tile. The wizard walks you through registering the issuer, creating a service account, and creating a federation rule.

The wizard creates these resources for you. Use the following values whether you enter them in the wizard or send them to the [Admin API](https://platform.claude.com/docs/en/manage-claude/wif-admin-api):

**Federation issuer:** Select **v2.0 (login.microsoftonline.com)** in the wizard’s **Token issuer** selector. (The selector defaults to v1. That default serves tenants whose existing registrations emit v1.0 tokens.) Entra publishes an OIDC discovery document at the tenant-specific issuer URL, so use discovery mode. Each Microsoft Entra tenant you federate needs its own issuer record.

```json
{
  "name": "azure-prod-tenant",
  "issuer_url": "https://login.microsoftonline.com/<TENANT_ID>/v2.0",
  "jwks": { "type": "discovery" },
  "max_jwt_lifetime_seconds": 7500
}
```

<Warning>
  The **Connect workload** wizard’s **Microsoft Entra** tile creates the issuer with `max_jwt_lifetime_seconds` set to `7500` (a little over 2 hours). That value covers the default 60- to 90-minute lifetime of `client_credentials` tokens. A tenant token-lifetime policy or Continuous Access Evaluation (CAE) can extend that lifetime. If your decoded token’s `exp` minus `iat` exceeds 7,500 seconds, edit the issuer on the **Issuers** tab of the [Workload identity](https://platform.claude.com/keys/workload-identity) page in the Claude Console and raise `max_jwt_lifetime_seconds` to match. Until you do, exchanges fail with the opaque `401` `authentication_error` response (message `Authentication failed`). If your tenant also runs managed identity workloads from [Use a managed identity](https://platform.claude.com/docs/en/manage-claude/wif-providers/azure#use-a-managed-identity), use that section’s `86400` value, which covers both paths.
</Warning>

A longer accepted lifetime means a leaked Entra token stays exchangeable for longer. If a token leaks, disable the federation rule. A tight `oid` match limits which identities can exchange a token, as described in [Scope your rule](https://platform.claude.com/docs/en/manage-claude/wif-providers/azure#scope-your-rule).

**Federation rule:** Match on the managed identity’s object ID and your tenant ID. For the v2.0 tokens this guide configures, the `audience` value is the audience app registration’s client ID (the `<APP_ID>` GUID from [Register the token audience](https://platform.claude.com/docs/en/manage-claude/wif-providers/azure#register-the-token-audience)). Use the exact `aud` value from your decoded token.

```json
{
  "name": "azure-inference-worker",
  "issuer_id": "fdis_...",
  "match": {
    "audience": "<APP_ID>",
    "claims": {
      "oid": "9f8e7d6c-1a2b-3c4d-5e6f-...",
      "tid": "<TENANT_ID>"
    }
  },
  "target": {
    "type": "service_account",
    "service_account_id": "svac_..."
  },
  "workspace_id": "wrkspc_...",
  "oauth_scope": "workspace:developer",
  "token_lifetime_seconds": 600
}
```

`token_lifetime_seconds` is the lifetime of the Anthropic access token the exchange returns, not of the Entra token. The SDK refreshes the access token for you.

### Acquire and use the token

At runtime, the pod performs the two-hop exchange. It sends the Kubernetes-projected token (the file at `AZURE_FEDERATED_TOKEN_FILE`) to Entra’s token endpoint as a federated `client_credentials` assertion. It then exchanges the resulting Entra access token at `POST /v1/oauth/token`. The SDK handles the second exchange and the refresh loop when you supply `identity_token_provider` (typescript: `identityTokenProvider`; php: `identityProvider`; csharp: `IdentityTokenProvider`; go: `option.WithFederationTokenProvider()`; java: `IdentityTokenConfig`; rust: `.identity_token()`), as shown in the following examples. Where that option takes a token provider, the SDK calls it again for each refresh.

Two different client IDs appear in the samples. `<APP_ID>` is the audience app registration’s client ID from [Register the token audience](https://platform.claude.com/docs/en/manage-claude/wif-providers/azure#register-the-token-audience). The scope `api://<APP_ID>/.default` asks Entra for a token addressed to that audience. `AZURE_CLIENT_ID`, which the webhook injects, is the managed identity’s client ID and identifies the caller. Do not substitute one for the other.

<Tip>
  If your workload already uses the Azure Identity client library, get the Entra token from it (`DefaultAzureCredential` with the scope `api://<APP_ID>/.default`) instead of performing the two-hop exchange yourself. Supply it to `identity_token_provider` (typescript: `identityTokenProvider`; php: `identityProvider`; csharp: `IdentityTokenProvider`; go: `option.WithFederationTokenProvider()`; java: `IdentityTokenConfig`; rust: `.identity_token()`) the way the examples do. The library reads the same `AZURE_FEDERATED_TOKEN_FILE`, `AZURE_CLIENT_ID`, and `AZURE_TENANT_ID` environment variables and handles the Entra exchange.
</Tip>

<CodeGroup>
  ```bash cURL
  # 1. Exchange the Kubernetes-projected token (at $AZURE_FEDERATED_TOKEN_FILE)
  #    for an Entra-issued JWT.
  ENTRA_JWT=$(curl -sS "https://login.microsoftonline.com/$AZURE_TENANT_ID/oauth2/v2.0/token" \
    -d grant_type=client_credentials \
    -d "client_id=$AZURE_CLIENT_ID" \
    --data-urlencode "scope=api://<APP_ID>/.default" \
    -d client_assertion_type=urn:ietf:params:oauth:client-assertion-type:jwt-bearer \
    --data-urlencode "client_assertion@$AZURE_FEDERATED_TOKEN_FILE" \
    | jq -r .access_token)

  # 2. Exchange the Entra JWT for an Anthropic access token.
  ACCESS_TOKEN=$(curl -sS https://api.anthropic.com/v1/oauth/token \
    -H "content-type: application/json" \
    -d @- <<JSON | jq -r .access_token
  {
    "grant_type": "urn:ietf:params:oauth:grant-type:jwt-bearer",
    "assertion": "$ENTRA_JWT",
    "federation_rule_id": "$ANTHROPIC_FEDERATION_RULE_ID",
    "organization_id": "$ANTHROPIC_ORGANIZATION_ID",
    "service_account_id": "$ANTHROPIC_SERVICE_ACCOUNT_ID",
    "workspace_id": "$ANTHROPIC_WORKSPACE_ID"
  }
  JSON
  )

  # 3. Call the Claude API.
  curl -sS https://api.anthropic.com/v1/messages \
    -H "authorization: Bearer $ACCESS_TOKEN" \
    -H "anthropic-version: 2026-10-21" \
    -H "content-type: application/json" \
    -d '{
      "model": "claude-opus-5-6",
      "max_tokens": 1024,
      "messages": [{"role": "user", "content": "Hello from Azure"}]
    }'
  ```

  ```bash CLI
  # 1. Exchange the Kubernetes-projected token for an Entra-issued access
  # token and write it to a temp file the CLI can read.
  export ANTHROPIC_IDENTITY_TOKEN_FILE=$(mktemp)
  trap 'rm -f "$ANTHROPIC_IDENTITY_TOKEN_FILE"' EXIT
  curl -sS "https://login.microsoftonline.com/$AZURE_TENANT_ID/oauth2/v2.0/token" \
    -d client_id="$AZURE_CLIENT_ID" \
    -d grant_type=client_credentials \
    --data-urlencode "scope=api://<APP_ID>/.default" \
    -d client_assertion_type=urn:ietf:params:oauth:client-assertion-type:jwt-bearer \
    --data-urlencode client_assertion@"$AZURE_FEDERATED_TOKEN_FILE" \
    | jq -r .access_token > "$ANTHROPIC_IDENTITY_TOKEN_FILE"

  # 2. Call the Claude API. ANTHROPIC_FEDERATION_RULE_ID,
  # ANTHROPIC_ORGANIZATION_ID, and ANTHROPIC_SERVICE_ACCOUNT_ID are read
  # from the environment.
  # For a rule enabled for all workspaces or more than one, set ANTHROPIC_PROFILE
  # to a federation profile that sets workspace_id.
  ant messages create \
    --model claude-opus-5-6 \
    --max-tokens 1024 \
    --message '{role: user, content: "Hello from Azure"}'
  ```

  ```python Python
  import os
  from pathlib import Path

  import anthropic
  import requests
  from anthropic import WorkloadIdentityCredentials


  def fetch_entra_token_via_federation() -> str:
      federated_token = Path(os.environ["AZURE_FEDERATED_TOKEN_FILE"]).read_text()
      response = requests.post(
          f"https://login.microsoftonline.com/{os.environ['AZURE_TENANT_ID']}/oauth2/v2.0/token",
          data={
              "client_id": os.environ["AZURE_CLIENT_ID"],
              "grant_type": "client_credentials",
              "scope": "api://<APP_ID>/.default",
              "client_assertion_type": "urn:ietf:params:oauth:client-assertion-type:jwt-bearer",
              "client_assertion": federated_token,
          },
          timeout=5,
      )
      response.raise_for_status()
      return response.json()["access_token"]


  client = anthropic.Anthropic(
      credentials=WorkloadIdentityCredentials(
          identity_token_provider=fetch_entra_token_via_federation,
          federation_rule_id=os.environ["ANTHROPIC_FEDERATION_RULE_ID"],
          organization_id=os.environ["ANTHROPIC_ORGANIZATION_ID"],
          service_account_id=os.environ["ANTHROPIC_SERVICE_ACCOUNT_ID"],
          workspace_id=os.environ.get("ANTHROPIC_WORKSPACE_ID"),
      ),
  )

  message = client.messages.create(
      model="claude-opus-5-6",
      max_tokens=1024,
      messages=[{"role": "user", "content": "Hello from Azure"}],
  )
  print(next(block.text for block in message.content if block.type == "text"))
  ```

  ```typescript TypeScript
  import Anthropic from "@anthropic-ai/sdk";
  import { oidcFederationProvider } from "@anthropic-ai/sdk/lib/credentials/oidc-federation";
  import { readFile } from "node:fs/promises";

  async function fetchEntraTokenViaFederation(): Promise<string> {
    const federatedToken = await readFile(process.env.AZURE_FEDERATED_TOKEN_FILE!, "utf8");
    const response = await fetch(
      `https://login.microsoftonline.com/${process.env.AZURE_TENANT_ID}/oauth2/v2.0/token`,
      {
        method: "POST",
        headers: { "content-type": "application/x-www-form-urlencoded" },
        body: new URLSearchParams({
          client_id: process.env.AZURE_CLIENT_ID!,
          grant_type: "client_credentials",
          scope: "api://<APP_ID>/.default",
          client_assertion_type: "urn:ietf:params:oauth:client-assertion-type:jwt-bearer",
          client_assertion: federatedToken
        })
      }
    );
    const body = (await response.json()) as { access_token: string };
    return body.access_token;
  }

  const client = new Anthropic({
    credentials: oidcFederationProvider({
      identityTokenProvider: fetchEntraTokenViaFederation,
      federationRuleId: process.env.ANTHROPIC_FEDERATION_RULE_ID!,
      organizationId: process.env.ANTHROPIC_ORGANIZATION_ID!,
      serviceAccountId: process.env.ANTHROPIC_SERVICE_ACCOUNT_ID,
      workspaceId: process.env.ANTHROPIC_WORKSPACE_ID,
      baseURL: "https://api.anthropic.com",
      fetch
    })
  });

  const message = await client.messages.create({
    model: "claude-opus-5-6",
    max_tokens: 1024,
    messages: [{ role: "user", content: "Hello from Azure" }]
  });
  for (const block of message.content) {
    if (block.type === "text") {
      console.log(block.text);
    }
  }
  ```

  ```csharp C#
  using Anthropic.Credentials;
  // ...

  var credentials = new WorkloadIdentityCredentials(new WorkloadIdentityOptions
  {
      FederationRuleId = Environment.GetEnvironmentVariable("ANTHROPIC_FEDERATION_RULE_ID")!,
      OrganizationId = Environment.GetEnvironmentVariable("ANTHROPIC_ORGANIZATION_ID"),
      ServiceAccountId = Environment.GetEnvironmentVariable("ANTHROPIC_SERVICE_ACCOUNT_ID"),
      WorkspaceId = Environment.GetEnvironmentVariable("ANTHROPIC_WORKSPACE_ID"),
      IdentityTokenProvider = new EntraFederationTokenProvider(),
  });
  using var client = new AnthropicClient(new ClientOptions { Credentials = credentials });

  var message = await client.Messages.Create(new()
  {
      Model = Model.ClaudeOpus5_6,
      MaxTokens = 1024,
      Messages = [new UserMessageParam { Content = "Hello from Azure" }],
  });
  foreach (var block in message.Content)
  {
      if (block.Value is TextBlock textBlock)
      {
          Console.WriteLine(textBlock.Text);
      }
  }

  class EntraFederationTokenProvider : IIdentityTokenProvider
  {
      private static readonly HttpClient Http = new();

      public async Task<string> GetIdentityTokenAsync(CancellationToken ct = default)
      {
          var federatedToken = await File.ReadAllTextAsync(
              Environment.GetEnvironmentVariable("AZURE_FEDERATED_TOKEN_FILE")!, ct);
          var tenantId = Environment.GetEnvironmentVariable("AZURE_TENANT_ID");
          var form = new FormUrlEncodedContent(new Dictionary<string, string>
          {
              ["client_id"] = Environment.GetEnvironmentVariable("AZURE_CLIENT_ID")!,
              ["grant_type"] = "client_credentials",
              ["scope"] = "api://<APP_ID>/.default",
              ["client_assertion_type"] = "urn:ietf:params:oauth:client-assertion-type:jwt-bearer",
              ["client_assertion"] = federatedToken,
          });
          var response = await Http.PostAsync(
              $"https://login.microsoftonline.com/{tenantId}/oauth2/v2.0/token", form, ct);
          response.EnsureSuccessStatusCode();
          using var json = await JsonDocument.ParseAsync(
              await response.Content.ReadAsStreamAsync(ct), default, ct);
          return json.RootElement.GetProperty("access_token").GetString()!;
      }
  }
  ```

  ```go Go
  package main

  import (
  	"context"
  	"encoding/json"
  	"fmt"
  	"net/http"
  	"net/url"
  	"os"
  	"strings"

  	"github.com/anthropics/anthropic-sdk-go/v2"
  	"github.com/anthropics/anthropic-sdk-go/v2/option"
  )

  func fetchEntraTokenViaFederation(ctx context.Context) (string, error) {
  	federatedToken, err := os.ReadFile(os.Getenv("AZURE_FEDERATED_TOKEN_FILE"))
  	if err != nil {
  		return "", err
  	}
  	form := url.Values{
  		"client_id":             {os.Getenv("AZURE_CLIENT_ID")},
  		"grant_type":            {"client_credentials"},
  		"scope":                 {"api://<APP_ID>/.default"},
  		"client_assertion_type": {"urn:ietf:params:oauth:client-assertion-type:jwt-bearer"},
  		"client_assertion":      {strings.TrimSpace(string(federatedToken))},
  	}
  	tokenURL := "https://login.microsoftonline.com/" + os.Getenv("AZURE_TENANT_ID") + "/oauth2/v2.0/token"
  	req, err := http.NewRequestWithContext(ctx, http.MethodPost, tokenURL, strings.NewReader(form.Encode()))
  	if err != nil {
  		return "", err
  	}
  	req.Header.Set("content-type", "application/x-www-form-urlencoded")
  	resp, err := http.DefaultClient.Do(req)
  	if err != nil {
  		return "", err
  	}
  	defer resp.Body.Close()
  	var body struct {
  		AccessToken string `json:"access_token"`
  	}
  	if err := json.NewDecoder(resp.Body).Decode(&body); err != nil {
  		return "", err
  	}
  	return body.AccessToken, nil
  }

  func main() {
  	client := anthropic.NewClient(
  		option.WithFederationTokenProvider(option.IdentityTokenFunc(fetchEntraTokenViaFederation), option.FederationOptions{
  			FederationRuleID: os.Getenv("ANTHROPIC_FEDERATION_RULE_ID"),
  			OrganizationID:   os.Getenv("ANTHROPIC_ORGANIZATION_ID"),
  			ServiceAccountID: os.Getenv("ANTHROPIC_SERVICE_ACCOUNT_ID"),
  			WorkspaceID:      os.Getenv("ANTHROPIC_WORKSPACE_ID"),
  		}),
  	)
  	message, err := client.Messages.New(context.TODO(), anthropic.MessageNewParams{
  		Model:     anthropic.ModelClaudeOpus5_6,
  		MaxTokens: 1024,
  		Messages: []anthropic.MessageParam{
  			anthropic.NewUserMessage(anthropic.NewTextBlock("Hello from Azure")),
  		},
  	})
  	if err != nil {
  		panic(err)
  	}
  	for _, block := range message.Content {
  		if textBlock, ok := block.AsAny().(anthropic.TextBlock); ok {
  			fmt.Println(textBlock.Text)
  			break
  		}
  	}
  }
  ```

  ```java Java
  import com.anthropic.config.AuthenticationConfig;
  import com.anthropic.config.AuthenticationType;
  import com.anthropic.config.IdentityTokenConfig;
  import com.anthropic.config.InMemoryProfileConfigProvider;
  import com.anthropic.config.ProfileConfig;
  // ...
  import com.fasterxml.jackson.databind.ObjectMapper;
  import java.net.URI;
  import java.net.URLEncoder;
  import java.net.http.HttpClient;
  import java.net.http.HttpRequest;
  import java.net.http.HttpResponse;
  import java.nio.file.Files;
  import java.nio.file.Path;
  import java.util.Map;
  import java.util.stream.Collectors;
  import static java.nio.charset.StandardCharsets.UTF_8;

  void main() throws Exception {
      var form = Map.of(
              "client_id", System.getenv("AZURE_CLIENT_ID"),
              "grant_type", "client_credentials",
              "scope", "api://<APP_ID>/.default",
              "client_assertion_type", "urn:ietf:params:oauth:client-assertion-type:jwt-bearer",
              "client_assertion", Files.readString(Path.of(System.getenv("AZURE_FEDERATED_TOKEN_FILE"))))
          .entrySet().stream()
          .map(entry -> entry.getKey() + "=" + URLEncoder.encode(entry.getValue(), UTF_8))
          .collect(Collectors.joining("&"));
      var request = HttpRequest.newBuilder(URI.create(
              "https://login.microsoftonline.com/" + System.getenv("AZURE_TENANT_ID") + "/oauth2/v2.0/token"))
          .header("content-type", "application/x-www-form-urlencoded")
          .POST(HttpRequest.BodyPublishers.ofString(form))
          .build();

      // The Java SDK takes the token itself or a file path, not a function; with
      // source("value"), path(...) holds the token. The SDK sends that same token
      // at every refresh of the Anthropic access token, which fails once it has
      // expired or, if it has a jti claim, been used. For a longer-running
      // process, pass source("file") and write a new token to the file before
      // each refresh.
      var response = HttpClient.newHttpClient().send(request, HttpResponse.BodyHandlers.ofString());
      String entraToken = new ObjectMapper().readTree(response.body()).get("access_token").asText();

      AnthropicClient client = AnthropicOkHttpClient.builder()
          .configurationProvider(InMemoryProfileConfigProvider.of(ProfileConfig.builder()
              .organizationId(System.getenv("ANTHROPIC_ORGANIZATION_ID"))
              .workspaceId(System.getenv("ANTHROPIC_WORKSPACE_ID"))
              .authentication(AuthenticationConfig.builder()
                  .type(AuthenticationType.OIDC_FEDERATION)
                  .federationRuleId(System.getenv("ANTHROPIC_FEDERATION_RULE_ID"))
                  .serviceAccountId(System.getenv("ANTHROPIC_SERVICE_ACCOUNT_ID"))
                  .identityToken(IdentityTokenConfig.builder()
                      .source("value")
                      .path(entraToken)
                      .build())
                  .build())
              .build()))
          .build();

      var message = client.messages().create(MessageCreateParams.builder()
          .model(Model.CLAUDE_OPUS_5_6)
          .maxTokens(1024)
          .addUserMessage("Hello from Azure")
          .build());

      IO.println(message.content());
  }
  ```

  ```php PHP
  use Anthropic\Client;
  use Anthropic\Lib\Credentials\CredentialResult;
  use Anthropic\Lib\Credentials\IdentityTokenProvider;
  use Anthropic\Lib\Credentials\TokenCache;
  use Anthropic\Lib\Credentials\WorkloadIdentityCredentials;
  use Anthropic\Messages\Model;

  class EntraIdentityTokenViaFederation implements IdentityTokenProvider
  {
      public function getIdentityToken(): string
      {
          $ch = curl_init('https://login.microsoftonline.com/' . getenv('AZURE_TENANT_ID') . '/oauth2/v2.0/token');
          curl_setopt_array($ch, [
              CURLOPT_RETURNTRANSFER => true,
              CURLOPT_POSTFIELDS => http_build_query([
                  'client_id' => getenv('AZURE_CLIENT_ID'),
                  'grant_type' => 'client_credentials',
                  'scope' => 'api://<APP_ID>/.default',
                  'client_assertion_type' => 'urn:ietf:params:oauth:client-assertion-type:jwt-bearer',
                  'client_assertion' => file_get_contents(getenv('AZURE_FEDERATED_TOKEN_FILE')),
              ]),
          ]);
          $body = json_decode(curl_exec($ch), true);
          curl_close($ch);
          return $body['access_token'];
      }
  }

  $client = new Client(
      credentials: new CredentialResult(
          provider: new TokenCache(new WorkloadIdentityCredentials(
              identityProvider: new EntraIdentityTokenViaFederation(),
              federationRuleId: getenv('ANTHROPIC_FEDERATION_RULE_ID'),
              organizationId: getenv('ANTHROPIC_ORGANIZATION_ID'),
              serviceAccountId: getenv('ANTHROPIC_SERVICE_ACCOUNT_ID'),
              workspaceId: getenv('ANTHROPIC_WORKSPACE_ID') ?: null,
          )),
      ),
  );

  $message = $client->messages->create(
      model: Model::CLAUDE_OPUS_5_6,
      maxTokens: 1024,
      messages: [['role' => 'user', 'content' => 'Hello from Azure']],
  );
  $textBlock = array_find($message->content, static fn ($block): bool => $block instanceof \Anthropic\Messages\TextBlock);
  echo $textBlock->text, PHP_EOL;
  ```

  ```ruby Ruby
  require "anthropic"
  require "json"
  require "net/http"

  def fetch_entra_token_via_federation
    tenant_id = ENV.fetch("AZURE_TENANT_ID")
    federated_token = File.read(ENV.fetch("AZURE_FEDERATED_TOKEN_FILE"))
    response = Net::HTTP.post_form(
      URI("https://login.microsoftonline.com/#{tenant_id}/oauth2/v2.0/token"),
      "client_id" => ENV.fetch("AZURE_CLIENT_ID"),
      "grant_type" => "client_credentials",
      "scope" => "api://<APP_ID>/.default",
      "client_assertion_type" => "urn:ietf:params:oauth:client-assertion-type:jwt-bearer",
      "client_assertion" => federated_token
    )
    JSON.parse(response.body).fetch("access_token")
  end

  client = Anthropic::Client.new(
    credentials: Anthropic::Credentials::WorkloadIdentity.new(
      identity_token_provider: -> { fetch_entra_token_via_federation },
      federation_rule_id: ENV.fetch("ANTHROPIC_FEDERATION_RULE_ID"),
      organization_id: ENV.fetch("ANTHROPIC_ORGANIZATION_ID"),
      service_account_id: ENV.fetch("ANTHROPIC_SERVICE_ACCOUNT_ID"),
      workspace_id: ENV["ANTHROPIC_WORKSPACE_ID"]
    )
  )

  message = client.messages.create(
    model: Anthropic::Model::CLAUDE_OPUS_5_6,
    max_tokens: 1024,
    messages: [{role: "user", content: "Hello from Azure"}]
  )
  puts message.content.find { |block| block.is_a?(Anthropic::Models::TextBlock) }.text
  ```

  ```rust Rust
  // cargo add reqwest --features form,json
  use std::{env, time::Duration};

  use anthropic::{
      ClientBuilder,
      credentials::{IdentityToken, WorkloadIdentity},
      types::messages::{MessageCreateParams, MessageParam, Model},
  };
  use tokio::fs;

  const JWT_BEARER: &str = "urn:ietf:params:oauth:client-assertion-type:jwt-bearer";

  #[derive(serde::Deserialize)]
  struct TokenResponse {
      access_token: String,
  }

  async fn fetch_entra_token_via_federation() -> anyhow::Result<String> {
      let federated_token = fs::read_to_string(env::var("AZURE_FEDERATED_TOKEN_FILE")?).await?;
      let tenant_id = env::var("AZURE_TENANT_ID")?;
      let url = format!("https://login.microsoftonline.com/{tenant_id}/oauth2/v2.0/token");
      let response = reqwest::Client::new()
          .post(url)
          .form(&[
              ("client_id", env::var("AZURE_CLIENT_ID")?.as_str()),
              ("grant_type", "client_credentials"),
              ("scope", "api://<APP_ID>/.default"),
              ("client_assertion_type", JWT_BEARER),
              ("client_assertion", &federated_token),
          ])
          .timeout(Duration::from_secs(5))
          .send()
          .await?;
      let token: TokenResponse = response.error_for_status()?.json().await?;
      Ok(token.access_token)
  }

  #[tokio::main]
  async fn main() -> anyhow::Result<()> {
      let workload = WorkloadIdentity::builder()
          .identity_token(IdentityToken::from_fn(fetch_entra_token_via_federation))
          .federation_rule_id(env::var("ANTHROPIC_FEDERATION_RULE_ID")?)
          .organization_id(env::var("ANTHROPIC_ORGANIZATION_ID")?)
          .service_account_id(env::var("ANTHROPIC_SERVICE_ACCOUNT_ID")?)
          .workspace_id(env::var("ANTHROPIC_WORKSPACE_ID").unwrap_or_default())
          .build();
      let client = ClientBuilder::from_env().credentials(workload).build()?;

      let question = MessageParam::user("Hello from Azure");
      let params = MessageCreateParams::builder()
          .model(Model::ClaudeOpus5_6)
          .max_tokens(1024)
          .messages([question])
          .build();
      let message = client.messages().create(params).await?;
      println!("{}", message.text());
      Ok(())
  }
  ```
</CodeGroup>

### Verify the setup

From inside a labeled pod, run the sample in [Acquire and use the token on AKS](https://platform.claude.com/docs/en/manage-claude/wif-providers/azure#acquire-and-use-the-token-2). A successful exchange returns a `200` with an `access_token` starting with `sk-ant-oat01-` and an `expires_in` value in seconds. If the exchange fails with the opaque `401` `authentication_error` response (message `Authentication failed`), check the [authentication history page](https://platform.claude.com/keys/workload-identity?tab=history) in the Claude Console for the deny reason. Then decode the Entra-issued token (see [Troubleshoot a failed exchange](https://platform.claude.com/docs/en/manage-claude/wif-reference#troubleshoot-a-failed-exchange) for the command) and check the most common Azure-side causes:

* **Issuer mismatch:** The registered `issuer_url` must match the token’s `iss` claim exactly. A v2.0 token carries `https://login.microsoftonline.com/<TENANT_ID>/v2.0`. If the decoded `ver` claim is `1.0`, see [If your tokens are v1.0](https://platform.claude.com/docs/en/manage-claude/wif-providers/azure#if-your-tokens-are-v1-0).
* **Token lifetime:** If a tenant token-lifetime policy or CAE extends the `client_credentials` token past 7,500 seconds, raise the issuer’s `max_jwt_lifetime_seconds` as described in [Configure Anthropic for Entra Workload Identity on AKS](https://platform.claude.com/docs/en/manage-claude/wif-providers/azure#configure-anthropic-2).
* **Audience mismatch:** The rule’s `audience` must equal the token’s `aud` exactly: the audience app registration’s client ID for the v2.0 tokens this guide configures.
* **Claim name mismatch:** A rule that matches on a claim the token does not carry never passes. A v1.0 token carries the client ID in `appid`, not `azp`. See [If your tokens are v1.0](https://platform.claude.com/docs/en/manage-claude/wif-providers/azure#if-your-tokens-are-v1-0).

## If your tokens are v1.0

This guide configures the audience app registration with `api.requestedAccessTokenVersion: 2`, so every token it shows is v2.0. If you reuse an existing registration that leaves `requestedAccessTokenVersion` unset, Entra issues v1.0 tokens instead. Decode a sample token and check its `ver` claim. If it is `1.0`, four things change:

* **Issuer:** The `iss` claim is `https://sts.windows.net/<TENANT_ID>/` instead of `https://login.microsoftonline.com/<TENANT_ID>/v2.0`. Register the issuer URL exactly as your token’s `iss` claim carries it. The two URLs share the same JWKS, so discovery mode works for either.
* **Wizard selector:** Select **v1 (sts.windows.net)** in the **Connect workload** wizard’s **Token issuer** selector instead of **v2.0 (login.microsoftonline.com)**.
* **Audience:** The `aud` claim is the identifier URI you passed as `resource` (for example, `api://<APP_ID>`), not the registration’s client ID. Set the federation rule’s `audience` to the exact `aud` value from your decoded token.
* **Client ID claim:** The calling identity’s client ID appears in `appid`, not `azp`. The two claims never appear in the same token, so a rule that matches on `azp` never passes against a v1.0 token.

The `oid`, `sub`, and `tid` claims carry the same values in both versions, so the rest of this guide applies unchanged.

## Scope your rule

A federation rule can match the token’s subject with `subject_prefix` in addition to (or instead of) the `claims` map. See [Rule matching semantics](https://platform.claude.com/docs/en/manage-claude/wif-reference#rule-matching-semantics) for how the fields combine. Entra `sub` values for these identities are fixed-length canonical GUIDs, so a `subject_prefix` containing the full 36-character object ID matches only that subject. This is a property of Entra’s subject format, not of `subject_prefix` in general.

<Warning>
  Every identity in your tenant can request a token for the registered audience, so `audience` and `tid` alone do not identify a specific workload. A rule that omits an `oid` (or `azp`/`appid`) match, or that uses a wildcard or partial-GUID `subject_prefix`, authorizes every managed identity and service principal in the tenant.
</Warning>

Lock the rule’s `match` block to the narrowest scope that fits your use case:

* **Match `oid` as an exact value:** Set `claims.oid` to the managed identity’s full object ID. A `subject_prefix` set to that full object ID is equivalent (the Console wizard sets both). Never use a wildcard or partial-GUID `subject_prefix`, which matches more identities than you intend.
* **Pin `tid` as defense in depth:** The issuer URL already pins your tenant, but adding `claims.tid` guards against configuration drift if the issuer record is later edited.
* **Pin the audience:** Set `audience` to the exact `aud` value from your decoded token so the rule rejects tokens issued for other applications.
* **Use a separate rule for each managed identity:** Create one rule for each identity rather than one rule that authorizes several, so you can revoke a single workload’s access without affecting others.

## Next steps

* Review the full configuration model in [Workload Identity Federation](https://platform.claude.com/docs/en/manage-claude/workload-identity-federation).
* For AWS, Google Cloud, GitHub Actions, and Kubernetes, see [Identity providers](https://platform.claude.com/docs/en/manage-claude/workload-identity-federation#identity-providers).
* For environment variables, profile files, and credential precedence, see the [WIF reference](https://platform.claude.com/docs/en/manage-claude/wif-reference).