---
title: Use WIF with Okta
url: https://platform.claude.com/docs/en/manage-claude/wif-providers/okta
description: Federate Okta service application identities to the Claude API with Workload Identity Federation.
---

Okta can act as a workload identity provider by issuing OIDC access tokens to a **service application** through the OAuth 2.0 `client_credentials` grant. Your workload authenticates to Okta (typically with `private_key_jwt`, so you store no shared secret) and receives a signed JSON Web Token (JWT). It then exchanges that JWT with Anthropic for a short-lived access token.

The Okta authorization server’s issuer URL takes the form `https://<your-domain>.okta.com/oauth2/<auth-server-id>`. If you use the built-in default server, the path is `/oauth2/default`.

<Note>
  You must use an Okta **custom authorization server** (including the `default` one). External parties cannot validate tokens that the Okta org authorization server issues directly, because Okta does not publish signing keys for them. The org authorization server’s token endpoint is `/oauth2/v1/token`, with no authorization server ID in the path.
</Note>

This page shows one way to configure and authenticate to Okta. Make sure your configuration and authentication mechanisms follow your company’s guidance and security practices.

## Prerequisites

* Familiarity with [Workload Identity Federation (WIF) concepts](https://platform.claude.com/docs/en/manage-claude/workload-identity-federation#concepts): service accounts, federation issuers, and federation rules.
* An Okta organization with API Access Management enabled (required for custom authorization servers).
* Permission to create service accounts, federation issuers, and federation rules in the Claude Console for your Anthropic organization.
* A workload that can request a token from Okta’s `/v1/token` endpoint and reach `api.anthropic.com`.

## Configure Okta

At a high level you need to:

1. Create an Okta service application.
2. Configure your default authorization server (or create a new custom authorization server) with an audience, a scope, an access policy, and any custom claims you want to match on.

The exact navigation depends on your Okta org configuration and admin console version. The following numbered steps walk through one common path:

1. **Create a service app integration.** In the Okta Admin Console, create a new app integration of type **API Services** (OIDC, machine-to-machine). Note the generated **Client ID**.
2. **Configure client authentication.** For a keyless setup, select **Public key / Private key** (`private_key_jwt`) and register your workload’s public JWK. Alternatively, use a client secret if your environment can store one securely. For the following example, you might need to disable the Demonstrating Proof of Possession (DPoP) requirement on the application. Make sure your production setup meets your organization’s security requirements.
3. **Set the audience.** On your custom authorization server, set the audience to `https://api.anthropic.com` so issued access tokens carry that `aud` claim. Anthropic validates `aud` against this fixed value.
4. **Grant a scope.** On your custom authorization server, ensure at least one scope exists that the service app can request (for example, `anthropic.access`). Okta rejects `client_credentials` requests that do not include a granted scope.
5. **Create an access policy.** On your custom authorization server, create an access policy with at least one rule that allows your service app to request the scope you granted in step 4.
6. **(Optional) Add custom claims.** If you want to match on something other than the client ID, add a claim to the access token in your authorization server’s **Claims** tab.

For a service app using `client_credentials`, Okta sets the `sub` claim of the issued access token to the application’s **Client ID**, and `iss` to the authorization server’s issuer URL.

## Configure Anthropic

In the Claude Console, go to the [Workload identity](https://platform.claude.com/keys/workload-identity) page (`platform.claude.com/keys/workload-identity`), click **Connect workload**, and select **Custom OIDC**. The wizard walks you through registering the issuer, creating a service account, and creating a federation rule.

The wizard creates these resources for you. Use the following values whether you enter them in the wizard or send them to the [Admin API](https://platform.claude.com/docs/en/manage-claude/wif-admin-api):

**Federation issuer:** Use your Okta custom authorization server URL and discovery mode. Anthropic reads Okta’s `.well-known/openid-configuration` discovery document and fetches the JWKS from the `jwks_uri` it advertises.

```json
{
  "name": "okta-prod",
  "issuer_url": "https://acme.okta.com/oauth2/aus1a2b3c4d5e6f7g8h9",
  "jwks": { "type": "discovery" }
}
```

**Federation rule:** Match on the Okta `sub` claim, which is the service app’s Client ID. If you defined custom claims in Okta, you can match on those instead with the `claims` map or a Common Expression Language (CEL) `condition`.

```json
{
  "name": "okta-pipeline",
  "issuer_id": "fdis_...",
  "match": {
    "subject_prefix": "0oa1b2c3d4e5f6g7h8i9",
    "audience": "https://api.anthropic.com"
  },
  "target": { "type": "service_account", "service_account_id": "svac_..." },
  "workspace_id": "wrkspc_...",
  "oauth_scope": "workspace:developer",
  "token_lifetime_seconds": 600
}
```

## Acquire a token and call the Claude API

Platform-native providers (AWS, Google Cloud, Kubernetes) make a token available inside the workload’s runtime, through a projected file or local metadata endpoint. Okta does not. Your workload must call Okta’s token endpoint to obtain a JWT, then pass that JWT to the SDK as the identity token.

<CodeGroup>
  ```bash cURL
  # 1. Request an access token from Okta (client_credentials with private_key_jwt).
  OKTA_JWT=$(curl -sS "https://acme.okta.com/oauth2/aus1a2b3c4d5e6f7g8h9/v1/token" \
    -d grant_type=client_credentials \
    -d scope=anthropic.access \
    -d client_assertion_type=urn:ietf:params:oauth:client-assertion-type:jwt-bearer \
    --data-urlencode client_assertion="$SIGNED_CLIENT_ASSERTION" \
    | jq -r .access_token)

  # 2. Exchange the Okta JWT for an Anthropic access token.
  ACCESS_TOKEN=$(curl -sS https://api.anthropic.com/v1/oauth/token \
    -H "content-type: application/json" \
    -d @- <<JSON | jq -r .access_token
  {
    "grant_type": "urn:ietf:params:oauth:grant-type:jwt-bearer",
    "assertion": "$OKTA_JWT",
    "federation_rule_id": "$ANTHROPIC_FEDERATION_RULE_ID",
    "organization_id": "$ANTHROPIC_ORGANIZATION_ID",
    "service_account_id": "$ANTHROPIC_SERVICE_ACCOUNT_ID",
    "workspace_id": "$ANTHROPIC_WORKSPACE_ID"
  }
  JSON
  )

  # 3. Call the Claude API.
  curl https://api.anthropic.com/v1/messages \
    -H "authorization: Bearer $ACCESS_TOKEN" \
    -H "anthropic-version: 2026-10-21" \
    -H "content-type: application/json" \
    -d '{
      "model": "claude-opus-5-6",
      "max_tokens": 1024,
      "messages": [{"role": "user", "content": "Hello, Claude"}]
    }'
  ```

  ```bash CLI
  # 1. Request an access token from Okta and write it to a temp file.
  export ANTHROPIC_IDENTITY_TOKEN_FILE=$(mktemp)
  curl -sS "$OKTA_ISSUER/v1/token" \
    -d grant_type=client_credentials \
    -d scope=anthropic.access \
    -d client_assertion_type=urn:ietf:params:oauth:client-assertion-type:jwt-bearer \
    --data-urlencode client_assertion="$SIGNED_CLIENT_ASSERTION" \
    | jq -r .access_token > "$ANTHROPIC_IDENTITY_TOKEN_FILE"

  # 2. Call the Claude API. The CLI reads ANTHROPIC_FEDERATION_RULE_ID,
  # ANTHROPIC_ORGANIZATION_ID, ANTHROPIC_SERVICE_ACCOUNT_ID, and
  # ANTHROPIC_IDENTITY_TOKEN_FILE and performs the exchange.
  # For a rule enabled for all workspaces or more than one, set ANTHROPIC_PROFILE
  # to a federation profile that sets workspace_id.
  ant messages create \
    --model claude-opus-5-6 \
    --max-tokens 1024 \
    --message '{role: user, content: "Hello, Claude"}'
  ```

  ```python Python
  import os
  import httpx2
  import anthropic
  from anthropic import WorkloadIdentityCredentials


  def fetch_okta_token() -> str:
      response = httpx2.post(
          f"{os.environ['OKTA_ISSUER']}/v1/token",
          data={
              "grant_type": "client_credentials",
              "scope": "anthropic.access",
              "client_assertion_type": "urn:ietf:params:oauth:client-assertion-type:jwt-bearer",
              # Build the RFC 7523 client_assertion JWT signed with your Okta app's private key
              "client_assertion": build_signed_client_assertion(),
          },
      )
      response.raise_for_status()
      return response.json()["access_token"]


  client = anthropic.Anthropic(
      credentials=WorkloadIdentityCredentials(
          identity_token_provider=fetch_okta_token,
          federation_rule_id=os.environ["ANTHROPIC_FEDERATION_RULE_ID"],
          organization_id=os.environ["ANTHROPIC_ORGANIZATION_ID"],
          service_account_id=os.environ["ANTHROPIC_SERVICE_ACCOUNT_ID"],
          workspace_id=os.environ.get("ANTHROPIC_WORKSPACE_ID"),
      ),
  )

  message = client.messages.create(
      model="claude-opus-5-6",
      max_tokens=1024,
      messages=[{"role": "user", "content": "Hello, Claude"}],
  )
  print(next(block.text for block in message.content if block.type == "text"))
  ```

  ```typescript TypeScript
  import Anthropic from "@anthropic-ai/sdk";
  import { oidcFederationProvider } from "@anthropic-ai/sdk/lib/credentials/oidc-federation";

  async function fetchOktaToken(): Promise<string> {
    const response = await fetch(`${process.env.OKTA_ISSUER}/v1/token`, {
      method: "POST",
      headers: { "content-type": "application/x-www-form-urlencoded" },
      body: new URLSearchParams({
        grant_type: "client_credentials",
        scope: "anthropic.access",
        client_assertion_type: "urn:ietf:params:oauth:client-assertion-type:jwt-bearer",
        // Build the RFC 7523 client_assertion JWT signed with your Okta app's private key
        client_assertion: buildSignedClientAssertion()
      })
    });
    const body = (await response.json()) as { access_token: string };
    return body.access_token;
  }

  const client = new Anthropic({
    credentials: oidcFederationProvider({
      identityTokenProvider: fetchOktaToken,
      federationRuleId: process.env.ANTHROPIC_FEDERATION_RULE_ID!,
      organizationId: process.env.ANTHROPIC_ORGANIZATION_ID!,
      serviceAccountId: process.env.ANTHROPIC_SERVICE_ACCOUNT_ID,
      workspaceId: process.env.ANTHROPIC_WORKSPACE_ID,
      baseURL: "https://api.anthropic.com",
      fetch
    })
  });

  const message = await client.messages.create({
    model: "claude-opus-5-6",
    max_tokens: 1024,
    messages: [{ role: "user", content: "Hello, Claude" }]
  });
  for (const block of message.content) {
    if (block.type === "text") {
      console.log(block.text);
    }
  }
  ```

  ```csharp C#
  using Anthropic.Credentials;
  // ...

  var credentials = new WorkloadIdentityCredentials(new WorkloadIdentityOptions
  {
      FederationRuleId = Environment.GetEnvironmentVariable("ANTHROPIC_FEDERATION_RULE_ID")!,
      OrganizationId = Environment.GetEnvironmentVariable("ANTHROPIC_ORGANIZATION_ID"),
      ServiceAccountId = Environment.GetEnvironmentVariable("ANTHROPIC_SERVICE_ACCOUNT_ID"),
      WorkspaceId = Environment.GetEnvironmentVariable("ANTHROPIC_WORKSPACE_ID"),
      IdentityTokenProvider = new OktaTokenProvider(),
  });
  using var client = new AnthropicClient(new ClientOptions { Credentials = credentials });

  var message = await client.Messages.Create(new()
  {
      Model = Model.ClaudeOpus5_6,
      MaxTokens = 1024,
      Messages = [new UserMessageParam { Content = "Hello, Claude" }],
  });
  foreach (var block in message.Content)
  {
      if (block.Value is TextBlock textBlock)
      {
          Console.WriteLine(textBlock.Text);
      }
  }

  class OktaTokenProvider : IIdentityTokenProvider
  {
      private static readonly HttpClient Http = new();

      public async Task<string> GetIdentityTokenAsync(CancellationToken ct = default)
      {
          var form = new FormUrlEncodedContent(new Dictionary<string, string>
          {
              ["grant_type"] = "client_credentials",
              ["scope"] = "anthropic.access",
              ["client_assertion_type"] = "urn:ietf:params:oauth:client-assertion-type:jwt-bearer",
              // Build the RFC 7523 client_assertion JWT signed with your Okta app's private key
              ["client_assertion"] = BuildSignedClientAssertion(),
          });
          var response = await Http.PostAsync(
              $"{Environment.GetEnvironmentVariable("OKTA_ISSUER")}/v1/token", form, ct);
          response.EnsureSuccessStatusCode();
          using var json = await JsonDocument.ParseAsync(
              await response.Content.ReadAsStreamAsync(ct), default, ct);
          return json.RootElement.GetProperty("access_token").GetString()!;
      }
  }
  ```

  ```go Go
  package main

  import (
  	"context"
  	"encoding/json"
  	"fmt"
  	"net/http"
  	"net/url"
  	"os"
  	"strings"

  	"github.com/anthropics/anthropic-sdk-go/v2"
  	"github.com/anthropics/anthropic-sdk-go/v2/option"
  )

  func fetchOktaToken(ctx context.Context) (string, error) {
  	form := url.Values{
  		"grant_type":            {"client_credentials"},
  		"scope":                 {"anthropic.access"},
  		"client_assertion_type": {"urn:ietf:params:oauth:client-assertion-type:jwt-bearer"},
  		// Build the RFC 7523 client_assertion JWT signed with your Okta app's private key
  		"client_assertion": {buildSignedClientAssertion()},
  	}
  	req, err := http.NewRequestWithContext(ctx, http.MethodPost,
  		os.Getenv("OKTA_ISSUER")+"/v1/token", strings.NewReader(form.Encode()))
  	if err != nil {
  		return "", err
  	}
  	req.Header.Set("content-type", "application/x-www-form-urlencoded")
  	resp, err := http.DefaultClient.Do(req)
  	if err != nil {
  		return "", err
  	}
  	defer resp.Body.Close()
  	var body struct {
  		AccessToken string `json:"access_token"`
  	}
  	if err := json.NewDecoder(resp.Body).Decode(&body); err != nil {
  		return "", err
  	}
  	return body.AccessToken, nil
  }

  func main() {
  	client := anthropic.NewClient(
  		option.WithFederationTokenProvider(option.IdentityTokenFunc(fetchOktaToken), option.FederationOptions{
  			FederationRuleID: os.Getenv("ANTHROPIC_FEDERATION_RULE_ID"),
  			OrganizationID:   os.Getenv("ANTHROPIC_ORGANIZATION_ID"),
  			ServiceAccountID: os.Getenv("ANTHROPIC_SERVICE_ACCOUNT_ID"),
  			WorkspaceID:      os.Getenv("ANTHROPIC_WORKSPACE_ID"),
  		}),
  	)
  	message, err := client.Messages.New(context.TODO(), anthropic.MessageNewParams{
  		Model:     anthropic.ModelClaudeOpus5_6,
  		MaxTokens: 1024,
  		Messages: []anthropic.MessageParam{
  			anthropic.NewUserMessage(anthropic.NewTextBlock("Hello, Claude")),
  		},
  	})
  	if err != nil {
  		panic(err)
  	}
  	for _, block := range message.Content {
  		if textBlock, ok := block.AsAny().(anthropic.TextBlock); ok {
  			fmt.Println(textBlock.Text)
  			break
  		}
  	}
  }
  ```

  ```java Java
  import com.anthropic.config.AuthenticationConfig;
  import com.anthropic.config.AuthenticationType;
  import com.anthropic.config.IdentityTokenConfig;
  import com.anthropic.config.InMemoryProfileConfigProvider;
  import com.anthropic.config.ProfileConfig;
  // ...
  import com.fasterxml.jackson.databind.ObjectMapper;
  import java.net.URI;
  import java.net.URLEncoder;
  import java.net.http.HttpClient;
  import java.net.http.HttpRequest;
  import java.net.http.HttpResponse;
  import java.util.Map;
  import java.util.stream.Collectors;
  import static java.nio.charset.StandardCharsets.UTF_8;

  void main() throws Exception {
      var form = Map.of(
              "grant_type", "client_credentials",
              "scope", "anthropic.access",
              "client_assertion_type", "urn:ietf:params:oauth:client-assertion-type:jwt-bearer",
              // Build the RFC 7523 client_assertion JWT signed with your Okta app's private key
              "client_assertion", buildSignedClientAssertion())
          .entrySet().stream()
          .map(entry -> entry.getKey() + "=" + URLEncoder.encode(entry.getValue(), UTF_8))
          .collect(Collectors.joining("&"));
      var request = HttpRequest.newBuilder(URI.create(System.getenv("OKTA_ISSUER") + "/v1/token"))
          .header("content-type", "application/x-www-form-urlencoded")
          .POST(HttpRequest.BodyPublishers.ofString(form))
          .build();

      // The Java SDK takes the token itself or a file path, not a function; with
      // source("value"), path(...) holds the token. The SDK sends that same token
      // at every refresh of the Anthropic access token, which fails once it has
      // expired or, if it has a jti claim, been used. For a longer-running
      // process, pass source("file") and write a new token to the file before
      // each refresh.
      var response = HttpClient.newHttpClient().send(request, HttpResponse.BodyHandlers.ofString());
      String oktaToken = new ObjectMapper().readTree(response.body()).get("access_token").asText();

      AnthropicClient client = AnthropicOkHttpClient.builder()
          .configurationProvider(InMemoryProfileConfigProvider.of(ProfileConfig.builder()
              .organizationId(System.getenv("ANTHROPIC_ORGANIZATION_ID"))
              .workspaceId(System.getenv("ANTHROPIC_WORKSPACE_ID"))
              .authentication(AuthenticationConfig.builder()
                  .type(AuthenticationType.OIDC_FEDERATION)
                  .federationRuleId(System.getenv("ANTHROPIC_FEDERATION_RULE_ID"))
                  .serviceAccountId(System.getenv("ANTHROPIC_SERVICE_ACCOUNT_ID"))
                  .identityToken(IdentityTokenConfig.builder()
                      .source("value")
                      .path(oktaToken)
                      .build())
                  .build())
              .build()))
          .build();

      var message = client.messages().create(MessageCreateParams.builder()
          .model(Model.CLAUDE_OPUS_5_6)
          .maxTokens(1024)
          .addUserMessage("Hello, Claude")
          .build());

      IO.println(message.content());
  }
  ```

  ```php PHP
  use Anthropic\Client;
  use Anthropic\Lib\Credentials\CredentialResult;
  use Anthropic\Lib\Credentials\IdentityTokenProvider;
  use Anthropic\Lib\Credentials\TokenCache;
  use Anthropic\Lib\Credentials\WorkloadIdentityCredentials;

  class OktaIdentityToken implements IdentityTokenProvider
  {
      public function getIdentityToken(): string
      {
          $ch = curl_init(getenv('OKTA_ISSUER') . '/v1/token');
          curl_setopt_array($ch, [
              CURLOPT_RETURNTRANSFER => true,
              CURLOPT_POSTFIELDS => http_build_query([
                  'grant_type' => 'client_credentials',
                  'scope' => 'anthropic.access',
                  'client_assertion_type' => 'urn:ietf:params:oauth:client-assertion-type:jwt-bearer',
                  // Build the RFC 7523 client_assertion JWT signed with your Okta app's private key
                  'client_assertion' => buildSignedClientAssertion(),
              ]),
          ]);
          $body = json_decode(curl_exec($ch), true);
          curl_close($ch);
          return $body['access_token'];
      }
  }

  $client = new Client(
      credentials: new CredentialResult(
          provider: new TokenCache(new WorkloadIdentityCredentials(
              identityProvider: new OktaIdentityToken(),
              federationRuleId: getenv('ANTHROPIC_FEDERATION_RULE_ID'),
              organizationId: getenv('ANTHROPIC_ORGANIZATION_ID'),
              serviceAccountId: getenv('ANTHROPIC_SERVICE_ACCOUNT_ID'),
              workspaceId: getenv('ANTHROPIC_WORKSPACE_ID') ?: null,
          )),
      ),
  );

  $message = $client->messages->create(
      model: 'claude-opus-5-6',
      maxTokens: 1024,
      messages: [['role' => 'user', 'content' => 'Hello, Claude']],
  );
  echo array_find($message->content, static fn ($block): bool => $block->type === 'text')->text, PHP_EOL;
  ```

  ```ruby Ruby
  require "anthropic"
  require "json"
  require "net/http"

  def fetch_okta_token
    uri = URI("#{ENV.fetch('OKTA_ISSUER')}/v1/token")
    response = Net::HTTP.post_form(
      uri,
      "grant_type" => "client_credentials",
      "scope" => "anthropic.access",
      "client_assertion_type" => "urn:ietf:params:oauth:client-assertion-type:jwt-bearer",
      # Build the RFC 7523 client_assertion JWT signed with your Okta app's private key
      "client_assertion" => build_signed_client_assertion
    )
    JSON.parse(response.body).fetch("access_token")
  end

  client = Anthropic::Client.new(
    credentials: Anthropic::Credentials::WorkloadIdentity.new(
      identity_token_provider: -> { fetch_okta_token },
      federation_rule_id: ENV.fetch("ANTHROPIC_FEDERATION_RULE_ID"),
      organization_id: ENV.fetch("ANTHROPIC_ORGANIZATION_ID"),
      service_account_id: ENV.fetch("ANTHROPIC_SERVICE_ACCOUNT_ID"),
      workspace_id: ENV["ANTHROPIC_WORKSPACE_ID"]
    )
  )

  message = client.messages.create(
    model: "claude-opus-5-6",
    max_tokens: 1024,
    messages: [{role: "user", content: "Hello, Claude"}]
  )
  puts message.content.find { it.type == :text }.text
  ```

  ```rust Rust
  // cargo add reqwest serde --features reqwest/form,reqwest/json,serde/derive
  use std::env;

  use anthropic::{
      ClientBuilder,
      credentials::{IdentityToken, WorkloadIdentity},
      types::messages::{MessageCreateParams, MessageParam, Model},
  };

  const JWT_BEARER: &str = "urn:ietf:params:oauth:client-assertion-type:jwt-bearer";

  // ...

  #[derive(serde::Deserialize)]
  struct TokenResponse {
      access_token: String,
  }

  async fn fetch_okta_token() -> anyhow::Result<String> {
      // Build the RFC 7523 client_assertion JWT signed with your Okta app's private key
      let assertion = build_signed_client_assertion();
      let response = reqwest::Client::new()
          .post(format!("{}/v1/token", env::var("OKTA_ISSUER")?))
          .form(&[
              ("grant_type", "client_credentials"),
              ("scope", "anthropic.access"),
              ("client_assertion_type", JWT_BEARER),
              ("client_assertion", &assertion),
          ])
          .send()
          .await?;
      let token: TokenResponse = response.error_for_status()?.json().await?;
      Ok(token.access_token)
  }

  #[tokio::main]
  async fn main() -> anyhow::Result<()> {
      let workload = WorkloadIdentity::builder()
          .identity_token(IdentityToken::from_fn(fetch_okta_token))
          .federation_rule_id(env::var("ANTHROPIC_FEDERATION_RULE_ID")?)
          .organization_id(env::var("ANTHROPIC_ORGANIZATION_ID")?)
          .service_account_id(env::var("ANTHROPIC_SERVICE_ACCOUNT_ID")?)
          .workspace_id(env::var("ANTHROPIC_WORKSPACE_ID").unwrap_or_default())
          .build();
      let client = ClientBuilder::from_env().credentials(workload).build()?;

      let question = MessageParam::user("Hello, Claude");
      let params = MessageCreateParams::builder()
          .model(Model::ClaudeOpus5_6)
          .max_tokens(1024)
          .messages([question])
          .build();
      let message = client.messages().create(params).await?;
      println!("{}", message.text());
      Ok(())
  }
  ```
</CodeGroup>

In the SDK, pass your Okta token to `identity_token_provider` (typescript: `identityTokenProvider`; php: `identityProvider`; csharp: `IdentityTokenProvider`; go: `option.WithFederationTokenProvider()`; java: `IdentityTokenConfig`; rust: `.identity_token()`). Where that option takes a token provider, the SDK calls the provider each time the Anthropic access token approaches expiry. The provider should return a fresh token on each call rather than caching one indefinitely. The `ant` CLI rereads `ANTHROPIC_IDENTITY_TOKEN_FILE` on each exchange, so refresh that file on a timer for long-running shells.

## Verify the setup

A successful exchange returns an `access_token` starting with `sk-ant-oat01-` and an `expires_in` value in seconds. If the exchange fails with the opaque `401` `authentication_error` response (message `Authentication failed`), check the [authentication history page](https://platform.claude.com/keys/workload-identity?tab=history) in the Claude Console for the deny reason. Then see [Troubleshoot a failed exchange](https://platform.claude.com/docs/en/manage-claude/wif-reference#troubleshoot-a-failed-exchange). The most common Okta-side cause is an `issuer_url` mismatch. The `issuer_url` must include the `/oauth2/<auth-server-id>` path, and the Okta org authorization server is not usable.

## Scope your rule

<Warning>
  Multiple service apps under the same Okta authorization server share the same issuer. A rule that omits `subject_prefix` matches every service app on that server, so any team that can register one could obtain a federated Anthropic token.
</Warning>

Lock the rule’s `match` block to the narrowest scope that fits your use case:

* **Pin the exact Client ID:** Set `subject_prefix` to the service app’s full Client ID with no trailing `*`.
* **Pin the audience:** Match the `audience` value you configured on the authorization server so Anthropic rejects tokens issued for a different audience.
* **Match on custom claims:** For finer-grained scoping, add claims in the authorization server’s **Claims** tab and match them with the rule’s `claims` map or a CEL `condition`.
* **Use one rule for each service app:** Create a separate federation rule for each service app rather than sharing one rule across apps.

## Next steps

* Review the [WIF reference](https://platform.claude.com/docs/en/manage-claude/wif-reference) for the full credential resolution order and profile configuration.
* See [Rule matching semantics](https://platform.claude.com/docs/en/manage-claude/wif-reference#rule-matching-semantics) to match on custom Okta claims with CEL expressions.