---
title: Use WIF with SPIFFE
url: https://platform.claude.com/docs/en/manage-claude/wif-providers/spiffe
description: Authenticate SPIFFE workloads to the Claude API using JWT-SVIDs from SPIRE or any other SPIFFE-conformant issuer.
---

[SPIFFE](https://spiffe.io/) is the CNCF standard for issuing identity to workloads. [SPIRE](https://spiffe.io/docs/latest/spire-about/) is its open-source reference implementation, and several commercial products also issue SPIFFE-conformant identities. Anthropic federates with any SPIFFE implementation that emits OIDC-compatible JWT-SVIDs. For a list of implementations, see [Commercial software that implements SPIFFE](https://spiffe.io/docs/latest/spiffe-about/overview/#commercial-software-that-implements-spiffe) on the SPIFFE project site.

In `discovery` mode, Anthropic reads an OIDC discovery document at a public HTTPS URL, subject to the constraints in [URL fields](https://platform.claude.com/docs/en/manage-claude/wif-reference#url-fields). In `inline` mode, you register the JSON Web Key Set (JWKS) directly.

The JWT-SVID spec defines `sub` as the workload’s SPIFFE ID, and the SPIFFE Workload API requires the caller to supply `aud` at fetch time. Those claims are therefore the same across implementations. Anthropic also requires `iss` and `iat`, and the JWT-SVID spec mandates neither, so configure your implementation to populate both. In SPIRE, `iss` is the `jwt_issuer` server setting, and SPIRE sets `iat` automatically. With those in place, the [Configure Anthropic](https://platform.claude.com/docs/en/manage-claude/wif-providers/spiffe#configure-anthropic), [Acquire and use the token](https://platform.claude.com/docs/en/manage-claude/wif-providers/spiffe#acquire-and-use-the-token), and [Scope your rule](https://platform.claude.com/docs/en/manage-claude/wif-providers/spiffe#scope-your-rule) sections of this guide apply to any SPIFFE implementation.

SPIFFE assigns every workload a stable identity URI of the form `spiffe://<trust-domain>/<path>`, and SPIRE issues that identity as a JWT-SVID on demand through the Workload API. A JWT-SVID is an ordinary signed JSON Web Token (JWT).

The [SPIRE OIDC Discovery Provider](https://github.com/spiffe/spire/blob/main/support/oidc-discovery-provider/README.md) connects a SPIRE trust domain to standard OIDC. This standalone helper publishes `/.well-known/openid-configuration` and a JWKS endpoint for the trust domain’s JWT signing keys. With the discovery provider running, a JWT-SVID validates like any other OIDC token. Register the discovery URL as a federation issuer and write a federation rule that matches the workload’s SPIFFE ID. Then have the workload present its JWT-SVID to Anthropic’s token-exchange endpoint.

This page’s examples use SPIRE and apply anywhere SPIRE Agent runs: Kubernetes pods, virtual machines, and bare-metal hosts.

<Note>
  If your Kubernetes cluster does not run SPIRE and you want to authenticate with the cluster’s native projected service-account tokens instead, see [Use WIF with Kubernetes](https://platform.claude.com/docs/en/manage-claude/wif-providers/kubernetes).
</Note>

## Prerequisites

* Familiarity with [Workload Identity Federation (WIF) concepts](https://platform.claude.com/docs/en/manage-claude/workload-identity-federation#concepts): service accounts, federation issuers, and federation rules.
* A SPIFFE deployment with workload identities issued, and registration entries for the workloads that need to call the Claude API. The examples on this page use SPIRE Server and Agent.
* An OIDC discovery endpoint for the trust domain (in SPIRE, the [OIDC Discovery Provider](https://github.com/spiffe/spire/blob/main/support/oidc-discovery-provider/README.md)) running with a publicly reachable HTTPS endpoint, or the JWKS exported for `inline` registration.
* Your SPIFFE issuer configured to set the `iss` claim on JWT-SVIDs to the value you register as the federation issuer’s `issuer_url`. For `discovery` mode, this is the discovery endpoint’s public URL (in SPIRE, the `jwt_issuer` server setting).
* JWT-SVIDs available to your workloads. WIF accepts JWT-SVIDs only, not X.509-SVIDs.
* Permission to create service accounts, federation issuers, and federation rules in the Claude Console for your Anthropic organization.

The audience value to request when fetching a JWT-SVID is always `https://api.anthropic.com`. Use this value in spiffe-helper’s `jwt_audience`, the Workload API `FetchJWTSVID` call, and the federation rule’s `audience` matcher.

## Configure SPIRE

The instructions in this section are SPIRE-specific. If you use a different SPIFFE issuer, configure its OIDC discovery endpoint and JWT-SVID retrieval according to its own documentation, then continue at [Configure Anthropic](https://platform.claude.com/docs/en/manage-claude/wif-providers/spiffe#configure-anthropic).

If you already run SPIRE with the OIDC Discovery Provider, federating with Anthropic requires three things on the SPIRE side:

* A `jwt_issuer` that matches the discovery URL
* A registration entry for the workload that calls the Claude API
* A way for that workload to fetch a JWT-SVID with the Anthropic audience

The following subsections walk through each. The configuration snippets show only the settings relevant to Anthropic federation, not complete SPIRE deployment configs.

<Tip>
  Setting up SPIRE for the first time? Deploy SPIRE Server and Agent following the [SPIRE quickstart](https://spiffe.io/docs/latest/try/), then add the [OIDC Discovery Provider](https://github.com/spiffe/spire/blob/main/support/oidc-discovery-provider/README.md) as a separate service alongside SPIRE Server. Discovery-mode federation depends on the provider being deployed and publicly reachable. The provider is not part of a default SPIRE install.
</Tip>

### Verify the JWT issuer

Anthropic validates a JWT-SVID by matching its `iss` claim against a registered federation issuer and fetching the JWKS from that issuer’s discovery document. Two SPIRE settings must agree on the same URL. SPIRE Server’s `jwt_issuer` becomes the `iss` claim in every issued JWT-SVID. The OIDC Discovery Provider’s `domains` list determines the host that serves the discovery document and JWKS. That shared URL is what you register with Anthropic.

The trust domain and the issuer URL are independent. The trust domain (`spiffe://prod.example.com`) scopes the `sub` claim. The issuer URL (`https://oidc-discovery.prod.example.com`) is where Anthropic fetches signing keys. They do not need to share a hostname.

Confirm `jwt_issuer` is set in SPIRE Server’s configuration and points at the discovery provider’s public URL. The following example also shows a default JWT-SVID lifetime. SPIRE’s built-in default is 5 minutes, which is short enough to require continuous rotation (see [Run spiffe-helper](https://platform.claude.com/docs/en/manage-claude/wif-providers/spiffe#run-spiffe-helper)). Anthropic’s token-exchange endpoint rejects any identity token whose lifetime exceeds the federation issuer’s configured maximum, which is 1 hour by default (see [Validation rules](https://platform.claude.com/docs/en/manage-claude/wif-reference#validation-rules)). This check applies to every SPIFFE implementation, not only SPIRE, so keep `default_jwt_svid_ttl` (or any override on a registration entry) at or below that maximum.

```text server.conf
server {
    trust_domain         = "prod.example.com"
    jwt_issuer           = "https://oidc-discovery.prod.example.com"
    default_jwt_svid_ttl = "5m"
    # ...
}
```

In the OIDC Discovery Provider’s configuration, the same hostname must appear under `domains`, and the provider must be able to reach SPIRE Server’s API socket. The provider serves the discovery document and JWKS over HTTPS. Terminate TLS with its built-in ACME support, or put it behind a load balancer that does.

```text oidc-discovery-provider.conf
domains = ["oidc-discovery.prod.example.com"]

server_api {
    address = "unix:///run/spire/sockets/private/api.sock"
}

acme {
    email        = "platform@example.com"
    tos_accepted = true
}
```

<Note>
  The example uses `server_api`, which connects the discovery provider to SPIRE Server’s privileged API socket. The provider also accepts a `workload_api` block (with `socket_path` and `trust_domain`) that obtains the bundle through a SPIRE Agent’s Workload API instead. Use it when the discovery provider should not have access to the Server API or runs on a node that cannot reach the Server.
</Note>

### Register the workload

Each workload that calls the Claude API needs a SPIRE registration entry that maps its runtime selectors to a SPIFFE ID. If the workload is already registered, note its SPIFFE ID, which you use in the federation rule’s `subject_prefix`. If not, register it. For a Kubernetes pod, the selectors are typically the namespace and Kubernetes service account:

```bash
# Replace NODE_UID with the node's UID:
#   kubectl get node <node-name> -o jsonpath='{.metadata.uid}'
spire-server entry create \
  -spiffeID spiffe://prod.example.com/ns/inference/sa/worker \
  -parentID spiffe://prod.example.com/spire/agent/k8s_psat/prod-cluster/NODE_UID \
  -selector k8s:ns:inference \
  -selector k8s:sa:worker
```

<Note>
  The `parentID` shown is a single node’s auto-generated agent ID. For cluster-wide registration, parent the entry to a [node alias](https://spiffe.io/docs/latest/deploying/registering/#mapping-workloads-to-multiple-nodes) so it matches workloads on every node, as the [SPIRE Kubernetes quickstart](https://spiffe.io/docs/latest/try/getting-started-k8s/) does.
</Note>

Workloads outside Kubernetes use host-level selectors such as `unix:uid:1000` (`unix:path` is also available but requires `discover_workload_path = true` in the agent’s unix workload attestor configuration). Clusters running [spire-controller-manager](https://github.com/spiffe/spire-controller-manager) can declare entries with the `ClusterSPIFFEID` custom resource instead of calling `spire-server entry create` directly.

### Run spiffe-helper

[spiffe-helper](https://github.com/spiffe/spiffe-helper) is a sidecar utility that connects to the SPIRE Agent socket, fetches a JWT-SVID for a given audience, writes it to a file, and refetches it before expiry. The helper runs in daemon mode by default. The following example sets `daemon_mode = true` explicitly.

```text helper.conf
agent_address = "/run/spire/sockets/agent.sock"
# The JWT-SVID file is written under cert_dir
cert_dir      = "/var/run/secrets/anthropic.com"
daemon_mode   = true

jwt_svids = [{
    jwt_audience       = "https://api.anthropic.com"
    jwt_svid_file_name = "token"
}]
```

In Kubernetes, run spiffe-helper as a sidecar container that shares a memory-backed `emptyDir` volume (`medium: Memory`) with your application container. The bearer SVID then never reaches the node’s disk. Mount the SPIRE Agent socket from the host into the sidecar, mount the shared volume at `/var/run/secrets/anthropic.com` in both containers, and set `ANTHROPIC_IDENTITY_TOKEN_FILE=/var/run/secrets/anthropic.com/token` on the application container. On VMs and bare metal, run spiffe-helper as a system service alongside the workload and point both at a shared directory.

## Configure Anthropic

In the Claude Console, go to the [Workload identity](https://platform.claude.com/keys/workload-identity) page (`platform.claude.com/keys/workload-identity`), click **Connect workload**, and select **Custom OIDC**. The wizard walks you through registering the issuer, creating a service account, and creating a federation rule.

The wizard creates these resources for you. Use the following values whether you enter them in the wizard or send them to the [Admin API](https://platform.claude.com/docs/en/manage-claude/wif-admin-api):

**Federation issuer:** Register the OIDC Discovery Provider’s public URL in `discovery` mode. Anthropic fetches `/.well-known/openid-configuration` from this URL and follows the returned `jwks_uri` to retrieve the trust domain’s signing keys.

```json
{
  "name": "spire-prod",
  "issuer_url": "https://oidc-discovery.prod.example.com",
  "jwks": { "type": "discovery" }
}
```

If the discovery provider is not reachable from the public internet, fetch the JWKS yourself (`curl https://oidc-discovery.prod.example.com/keys`). Then register the issuer with `"jwks": {"type": "inline", "keys": [...]}`, using the contents of the returned `keys` array. In `inline` mode, Anthropic only compares the `issuer_url` against the JWT-SVID’s `iss` claim and never attempts to reach it.

<Warning>
  SPIRE rotates JWT signing keys frequently, by default on the same schedule as the CA (`ca_ttl`, 24 hours). If you register the issuer with an inline JWKS instead of a discovery URL, you must update the JWKS every time SPIRE rotates. Add the new key before workloads start presenting it, and **remove superseded keys** once tokens signed with them have expired. Stale keys left in an inline JWKS remain trusted indefinitely.
</Warning>

To automate JWKS updates without exposing a public discovery endpoint, configure a SPIRE Server [BundlePublisher](https://spiffe.io/docs/latest/deploying/spire_server/#built-in-plugins) plugin (`aws_s3`, `gcp_cloudstorage`, or `k8s_configmap`) with `format = "jwks"`. The plugin pushes the JWT signing keys to external storage on every rotation. Then update the issuer’s inline keys through the Admin API. See [Federation issuers](https://platform.claude.com/docs/en/manage-claude/wif-admin-api#federation-issuers).

**Federation rule:** Match the JWT-SVID’s `sub` (the SPIFFE ID) and the `aud` you configured spiffe-helper to request. SPIFFE IDs are URI strings and `subject_prefix` matches them as opaque text, so an exact value or a trailing-`*` prefix match both work against them. For more complex patterns, use a Common Expression Language (CEL) `condition`.

```json
{
  "name": "spire-inference-worker",
  "issuer_id": "fdis_...",
  "match": {
    "subject_prefix": "spiffe://prod.example.com/ns/inference/sa/worker",
    "audience": "https://api.anthropic.com"
  },
  "target": {
    "type": "service_account",
    "service_account_id": "svac_..."
  },
  "workspace_id": "wrkspc_...",
  "oauth_scope": "workspace:developer",
  "token_lifetime_seconds": 600
}
```

`token_lifetime_seconds` is the lifetime of the Anthropic access token the exchange returns, not of the JWT-SVID. The SDK refreshes the access token automatically.

Be as specific as the workload allows. Loosen `subject_prefix` to `spiffe://prod.example.com/ns/inference/*` only if every workload registered under that path should map to the same Anthropic service account. Add the rule’s `fdrl_...` ID to the workload’s `ANTHROPIC_FEDERATION_RULE_ID` environment variable.

## Acquire and use the token

The SDK can get the JWT-SVID in two ways:

* **From a file.** spiffe-helper keeps the JWT-SVID in a file, and the SDK reads that file. This takes the least code and works in every SDK language.
* **From a token provider.** You pass the SDK a token provider that fetches the JWT-SVID from the SPIFFE Workload API, so you don’t need spiffe-helper. This needs a SPIFFE Workload API client library in your application’s language; Python and Go have mature ones. The Java SDK doesn’t accept a token provider, so in Java, use the file.

<Tabs>
  <Tab title="File-based with spiffe-helper">
    With spiffe-helper writing a fresh JWT-SVID to `/var/run/secrets/anthropic.com/token`, set `ANTHROPIC_IDENTITY_TOKEN_FILE` to that path. Also set the other federation environment variables that the following sample reads. The SDK reads the file on every token exchange, so it always picks up the most recently rotated SVID. It also refreshes the Anthropic access token automatically before it expires. See [Environment variables](https://platform.claude.com/docs/en/manage-claude/wif-reference#environment-variables) for where each value comes from.

    <CodeGroup>
      ```bash cURL
      JWT=$(cat "$ANTHROPIC_IDENTITY_TOKEN_FILE")

      ACCESS_TOKEN=$(curl -sS https://api.anthropic.com/v1/oauth/token \
        -H "content-type: application/json" \
        -d @- <<JSON | jq -r .access_token
      {
        "grant_type": "urn:ietf:params:oauth:grant-type:jwt-bearer",
        "assertion": "$JWT",
        "federation_rule_id": "$ANTHROPIC_FEDERATION_RULE_ID",
        "organization_id": "$ANTHROPIC_ORGANIZATION_ID",
        "service_account_id": "$ANTHROPIC_SERVICE_ACCOUNT_ID",
        "workspace_id": "$ANTHROPIC_WORKSPACE_ID"
      }
      JSON
      )

      curl https://api.anthropic.com/v1/messages \
        -H "authorization: Bearer $ACCESS_TOKEN" \
        -H "anthropic-version: 2026-10-21" \
        -H "content-type: application/json" \
        -d '{
          "model": "claude-opus-5-6",
          "max_tokens": 1024,
          "messages": [{"role": "user", "content": "Hello, Claude"}]
        }'
      ```

      ```bash CLI
      # Reads the JWT-SVID that spiffe-helper writes to
      # ANTHROPIC_IDENTITY_TOKEN_FILE, plus ANTHROPIC_FEDERATION_RULE_ID,
      # ANTHROPIC_ORGANIZATION_ID, and ANTHROPIC_SERVICE_ACCOUNT_ID.
      # For a rule enabled for all workspaces or more than one, set ANTHROPIC_PROFILE
      # to a federation profile that sets workspace_id.
      ant messages create \
        --model claude-opus-5-6 \
        --max-tokens 1024 \
        --message '{role: user, content: "Hello, Claude"}'
      ```

      ```python Python
      import anthropic

      # Reads the JWT-SVID that spiffe-helper writes to
      # ANTHROPIC_IDENTITY_TOKEN_FILE, plus ANTHROPIC_FEDERATION_RULE_ID,
      # ANTHROPIC_ORGANIZATION_ID, ANTHROPIC_SERVICE_ACCOUNT_ID, and ANTHROPIC_WORKSPACE_ID.
      client = anthropic.Anthropic()

      message = client.messages.create(
          model="claude-opus-5-6",
          max_tokens=1024,
          messages=[{"role": "user", "content": "Hello, Claude"}],
      )
      print(next(block.text for block in message.content if block.type == "text"))
      ```

      ```typescript TypeScript
      import Anthropic from "@anthropic-ai/sdk";

      // Reads the JWT-SVID that spiffe-helper writes to
      // ANTHROPIC_IDENTITY_TOKEN_FILE, plus ANTHROPIC_FEDERATION_RULE_ID,
      // ANTHROPIC_ORGANIZATION_ID, ANTHROPIC_SERVICE_ACCOUNT_ID, and ANTHROPIC_WORKSPACE_ID.
      const client = new Anthropic();

      const message = await client.messages.create({
        model: "claude-opus-5-6",
        max_tokens: 1024,
        messages: [{ role: "user", content: "Hello, Claude" }]
      });
      for (const block of message.content) {
        if (block.type === "text") {
          console.log(block.text);
        }
      }
      ```

      ```csharp C#
      // Reads the JWT-SVID that spiffe-helper writes to
      // ANTHROPIC_IDENTITY_TOKEN_FILE, plus ANTHROPIC_FEDERATION_RULE_ID,
      // ANTHROPIC_ORGANIZATION_ID, ANTHROPIC_SERVICE_ACCOUNT_ID, and ANTHROPIC_WORKSPACE_ID.
      using var client = new AnthropicClient();

      var message = await client.Messages.Create(new()
      {
          Model = Model.ClaudeOpus5_6,
          MaxTokens = 1024,
          Messages = [new UserMessageParam { Content = "Hello, Claude" }],
      });
      foreach (var block in message.Content)
      {
          if (block.Value is TextBlock textBlock)
          {
              Console.WriteLine(textBlock.Text);
          }
      }
      ```

      ```go Go
      // Reads the JWT-SVID that spiffe-helper writes to
      // ANTHROPIC_IDENTITY_TOKEN_FILE, plus ANTHROPIC_FEDERATION_RULE_ID,
      // ANTHROPIC_ORGANIZATION_ID, ANTHROPIC_SERVICE_ACCOUNT_ID, and ANTHROPIC_WORKSPACE_ID.
      client := anthropic.NewClient()

      message, err := client.Messages.New(context.TODO(), anthropic.MessageNewParams{
      	Model:     anthropic.ModelClaudeOpus5_6,
      	MaxTokens: 1024,
      	Messages: []anthropic.MessageParam{
      		anthropic.NewUserMessage(anthropic.NewTextBlock("Hello, Claude")),
      	},
      })
      if err != nil {
      	panic(err)
      }
      for _, block := range message.Content {
      	if textBlock, ok := block.AsAny().(anthropic.TextBlock); ok {
      		fmt.Println(textBlock.Text)
      		break
      	}
      }
      ```

      ```java Java
      // Reads the JWT-SVID that spiffe-helper writes to
      // ANTHROPIC_IDENTITY_TOKEN_FILE, plus ANTHROPIC_FEDERATION_RULE_ID,
      // ANTHROPIC_ORGANIZATION_ID, ANTHROPIC_SERVICE_ACCOUNT_ID, and ANTHROPIC_WORKSPACE_ID.
      AnthropicClient client = AnthropicOkHttpClient.fromEnv();

      var message = client.messages().create(MessageCreateParams.builder()
          .model(Model.CLAUDE_OPUS_5_6)
          .maxTokens(1024)
          .addUserMessage("Hello, Claude")
          .build());

      IO.println(message.content());
      ```

      ```php PHP
      use Anthropic\Client;

      // Reads the JWT-SVID that spiffe-helper writes to
      // ANTHROPIC_IDENTITY_TOKEN_FILE, plus ANTHROPIC_FEDERATION_RULE_ID,
      // ANTHROPIC_ORGANIZATION_ID, ANTHROPIC_SERVICE_ACCOUNT_ID, and ANTHROPIC_WORKSPACE_ID.
      $client = new Client();

      $message = $client->messages->create(
          model: 'claude-opus-5-6',
          maxTokens: 1024,
          messages: [['role' => 'user', 'content' => 'Hello, Claude']],
      );
      $textBlock = array_find($message->content, static fn ($block): bool => $block->type === 'text');
      echo $textBlock->text, PHP_EOL;
      ```

      ```ruby Ruby
      require "anthropic"

      # Reads the JWT-SVID that spiffe-helper writes to
      # ANTHROPIC_IDENTITY_TOKEN_FILE, plus ANTHROPIC_FEDERATION_RULE_ID,
      # ANTHROPIC_ORGANIZATION_ID, ANTHROPIC_SERVICE_ACCOUNT_ID, and ANTHROPIC_WORKSPACE_ID.
      client = Anthropic::Client.new

      message = client.messages.create(
        model: "claude-opus-5-6",
        max_tokens: 1024,
        messages: [{role: "user", content: "Hello, Claude"}]
      )
      puts message.content.find { it.type == :text }.text
      ```

      ```rust Rust
      // Reads the JWT-SVID that spiffe-helper writes to
      // ANTHROPIC_IDENTITY_TOKEN_FILE, plus ANTHROPIC_FEDERATION_RULE_ID,
      // ANTHROPIC_ORGANIZATION_ID, ANTHROPIC_SERVICE_ACCOUNT_ID, and ANTHROPIC_WORKSPACE_ID.
      let client = anthropic::Client::from_env()?;

      let question = MessageParam::user("Hello, Claude");
      let params = MessageCreateParams::new(Model::ClaudeOpus5_6, [question], 1024);
      let message = client.messages().create(params).await?;
      println!("{}", message.text());
      ```
    </CodeGroup>
  </Tab>

  <Tab title="Token provider through the SPIFFE Workload API">
    Workloads that use a SPIFFE Workload API client library can skip spiffe-helper, in every SDK language except Java. They pass the SDK a token provider that fetches a fresh JWT-SVID from the agent socket. The SDK calls the provider before each token exchange, so the workload always presents an unexpired SVID. Python ([py-spiffe](https://github.com/HewlettPackard/py-spiffe)) and Go ([go-spiffe](https://github.com/spiffe/go-spiffe)) have mature Workload API clients.

    <CodeGroup exclude="shell, typescript, java, csharp, php, ruby">
      ```python Python
      import os
      import anthropic
      from anthropic import WorkloadIdentityCredentials
      from spiffe import JwtSource

      AUDIENCE = "https://api.anthropic.com"

      # Connects to the SPIRE Agent socket at SPIFFE_ENDPOINT_SOCKET.
      jwt_source = JwtSource()


      def fetch_jwt_svid() -> str:
          svid = jwt_source.fetch_svid(audience={AUDIENCE})  # audience is a set of strings
          return svid.token


      client = anthropic.Anthropic(
          credentials=WorkloadIdentityCredentials(
              identity_token_provider=fetch_jwt_svid,
              federation_rule_id=os.environ["ANTHROPIC_FEDERATION_RULE_ID"],
              organization_id=os.environ["ANTHROPIC_ORGANIZATION_ID"],
              service_account_id=os.environ["ANTHROPIC_SERVICE_ACCOUNT_ID"],
              workspace_id=os.environ.get("ANTHROPIC_WORKSPACE_ID"),
          ),
      )

      message = client.messages.create(
          model="claude-opus-5-6",
          max_tokens=1024,
          messages=[{"role": "user", "content": "Hello, Claude"}],
      )
      print(next(block.text for block in message.content if block.type == "text"))
      ```

      ```go Go
      import (
      	"context"
      	"fmt"
      	"os"

      	"github.com/anthropics/anthropic-sdk-go/v2"
      	"github.com/anthropics/anthropic-sdk-go/v2/option"
      	"github.com/spiffe/go-spiffe/v2/svid/jwtsvid"
      	"github.com/spiffe/go-spiffe/v2/workloadapi"
      )
      // ...
      	const audience = "https://api.anthropic.com"

      	ctx := context.Background()
      	source, err := workloadapi.NewJWTSource(ctx)
      	if err != nil {
      		panic(err)
      	}
      	defer source.Close()

      	fetchJWTSVID := func(ctx context.Context) (string, error) {
      		svid, err := source.FetchJWTSVID(ctx, jwtsvid.Params{Audience: audience})
      		if err != nil {
      			return "", err
      		}
      		return svid.Marshal(), nil
      	}

      	client := anthropic.NewClient(
      		option.WithFederationTokenProvider(fetchJWTSVID, option.FederationOptions{
      			FederationRuleID: os.Getenv("ANTHROPIC_FEDERATION_RULE_ID"),
      			OrganizationID:   os.Getenv("ANTHROPIC_ORGANIZATION_ID"),
      			ServiceAccountID: os.Getenv("ANTHROPIC_SERVICE_ACCOUNT_ID"),
      			WorkspaceID:      os.Getenv("ANTHROPIC_WORKSPACE_ID"),
      		}),
      	)

      	message, err := client.Messages.New(ctx, anthropic.MessageNewParams{
      		Model:     anthropic.ModelClaudeOpus5_6,
      		MaxTokens: 1024,
      		Messages: []anthropic.MessageParam{
      			anthropic.NewUserMessage(anthropic.NewTextBlock("Hello, Claude")),
      		},
      	})
      	if err != nil {
      		panic(err)
      	}
      	for _, block := range message.Content {
      		if textBlock, ok := block.AsAny().(anthropic.TextBlock); ok {
      			fmt.Println(textBlock.Text)
      			break
      		}
      	}
      ```
    </CodeGroup>

    <Note>
      For other languages, fetch the JWT-SVID with your runtime’s SPIFFE Workload API client (or run `spire-agent api fetch jwt`) and write it to a file. Then set `ANTHROPIC_IDENTITY_TOKEN_FILE` to that path, as in the file-based tab.
    </Note>
  </Tab>
</Tabs>

## Verify the setup

Before integrating the SDK, fetch a JWT-SVID directly from SPIRE Agent and confirm the claims match what your federation rule expects. If you use a different SPIFFE implementation, fetch a JWT-SVID with its CLI or Workload API client and decode the payload the same way.

<Note>
  The Workload API attests the calling process. For a Kubernetes registration entry, run this command inside a pod that satisfies the entry’s selectors and has the agent socket mounted (for example, by using `kubectl exec`). On VMs and bare metal, run it as the user or process that matches the entry’s `unix:` selectors. Running from an unattested host shell returns `no identity issued`, which is the most common verify-step failure.
</Note>

```bash
spire-agent api fetch jwt \
  -audience https://api.anthropic.com \
  -socketPath /run/spire/sockets/agent.sock \
  -output json \
  | jq -r '.[0].svids[0].svid' \
  | jq -rR 'split(".")[1] | gsub("-";"+") | gsub("_";"/") | @base64d | fromjson'
```

The `-output json` flag returns the SVID response and bundle response as a two-element JSON array, so `jq -r '.[0].svids[0].svid'` extracts the bare token. If your SPIRE version has no `-output` flag, the command prints a labeled block instead. In that case, pipe the default output through `awk '/^[[:space:]]*eyJ/{print $1; exit}'` to extract the token line. Check that `iss` is the OIDC Discovery Provider URL you registered, `sub` is the workload’s SPIFFE ID, and `aud` contains `https://api.anthropic.com`. Then run the sample in [Acquire and use the token](https://platform.claude.com/docs/en/manage-claude/wif-providers/spiffe#acquire-and-use-the-token). A successful exchange returns an `access_token` starting with `sk-ant-oat01-`. If the exchange fails with the opaque `401` `authentication_error` response (message `Authentication failed`), check the [authentication history page](https://platform.claude.com/keys/workload-identity?tab=history) in the Claude Console for the deny reason. Then see [Troubleshoot a failed exchange](https://platform.claude.com/docs/en/manage-claude/wif-reference#troubleshoot-a-failed-exchange). The most common SPIRE-side cause is a mismatch between SPIRE Server’s `jwt_issuer` and the URL you registered as the federation issuer.

## Scope your rule

SPIFFE ID path conventions are operator-defined, so the federation rule’s `subject_prefix` matcher should reflect the path scheme your registration entries use. Common schemes include `spiffe://<trust-domain>/ns/<namespace>/sa/<service-account>` (the default emitted by the `ClusterSPIFFEID` resource in spire-controller-manager) and `spiffe://<trust-domain>/host/<hostname>/<service>` for VM and bare-metal workloads.

<Warning>
  A `subject_prefix` of `spiffe://prod.example.com/*` matches every workload in the trust domain. Without an `audience` matcher, the rule also accepts JWT-SVIDs issued for any audience, including ones the workload requested for unrelated relying parties.
</Warning>

Lock the rule’s `match` block to the narrowest scope that fits your use case:

* **Pin to one workload:** Set `subject_prefix` to the full SPIFFE ID with no trailing `*`.
* **Always set an audience:** Require `audience` on the rule and configure spiffe-helper (or the Workload API call) with the same value so Anthropic rejects SVIDs issued for other relying parties.
* **Scope by path segment:** Use `spiffe://prod.example.com/ns/inference/*` to match every workload registered under a namespace. Create a separate rule and Anthropic service account for each namespace rather than widening one rule.
* **Register one issuer for each trust domain:** Each SPIRE trust domain has its own signing keys and OIDC Discovery Provider. Register each as a separate federation issuer and bind rules to the issuer that owns the SPIFFE IDs they match.

## Next steps

<CardGroup cols={2}>
  <Card title="Use WIF with Okta" icon="lock" href="https://platform.claude.com/docs/en/manage-claude/wif-providers/okta">
    Federate Okta service application identities to the Claude API with Workload Identity Federation.
  </Card>

  <Card title="Workload Identity Federation" icon="cloud" href="https://platform.claude.com/docs/en/manage-claude/workload-identity-federation">
    Authenticate workloads to the Claude API with short-lived identity tokens from your own identity provider.
  </Card>

  <Card title="WIF reference" icon="book" href="https://platform.claude.com/docs/en/manage-claude/wif-reference">
    Environment variables, validation rules, profile configuration, and error reference for Workload Identity Federation.
  </Card>

  <Card title="Use WIF with Kubernetes" icon="cube" href="https://platform.claude.com/docs/en/manage-claude/wif-providers/kubernetes">
    Authenticate to the Claude API from self-managed Kubernetes clusters using projected service account tokens.
  </Card>
</CardGroup>
